# Manage your listing after publishing
Source: https://claude.com/docs/connectors/building/after-publishing

Update your MCP server, plugin, and directory listing after publication, keep your listing URL stable, and delist when you need to.

Once your connector or plugin is listed in the directory, you keep it current from the same developer portal you submitted from, at [claude.ai/directory/manage](https://claude.ai/directory/manage).

This page is for the developer who owns a published listing.

> [!NOTE]
>
> If your submission isn't live yet, see [Track your directory submission](/docs/directory/submission-status), which explains what each status in the portal means and who acts next.

You can [update what you've published](#update-a-published-connector-or-plugin), [track how a published plugin is used](#track-published-plugin-usage), [share your listing's permanent URL](#directory-listing-urls-are-permanent), or [delist](#delist-a-connector-or-plugin).

## Update a published connector or plugin

You don't resubmit to Anthropic to change a listed MCP server's tools or a listed plugin's files.

### MCP server changes

To add, change, or remove tools, deploy the change to your server. The tool names shown on your directory listing are part of the listing details, so update them with a [listing edit](/docs/connectors/building/managing-your-listing#edit-your-listing), which a reviewer approves.

### Plugin changes

To update a listed plugin, push to the branch or tag the directory tracks for it. The directory picks up the new commit, runs the same validation and security scan as your first submission, and shows the result as a new version on the plugin's page in the portal. If you set `version` in `plugin.json`, raise it with each release, because installed copies use it to tell that an update exists.

A version that doesn't pass, or that is held for a reviewer, doesn't take your listing down: the directory keeps serving the last published version until a newer one is published. [Submit a plugin](/docs/plugins/submit#update-a-published-plugin) covers how the directory finds new commits, how to have GitHub notify it on push, and how to change the tracked branch or tag.

### Listing details

For a connector, edit your description, categories, icon, and other listing details from the developer portal at [claude.ai/directory/manage](https://claude.ai/directory/manage). See [Manage your directory listing](/docs/connectors/building/managing-your-listing) for what you can edit directly and which changes require review.

A plugin listing's name and short description come from `plugin.json` and the README of the version that's live. To change them, edit those files and publish a new version, as [Plugin changes](#plugin-changes) describes. If an Anthropic reviewer edited either field during review, the listing keeps the reviewer's text. From the plugin's **Settings** tab in the developer portal, you can change which surfaces the plugin is listed on, your contact email, and your answer on whether the plugin collects or transmits user data.

## Track published plugin usage

A published plugin's page in the developer portal has a **Usage** tab. The portal is open to the people who [can submit](/docs/directory/publish#confirm-you-can-submit-to-the-directory). Use it to see how many accounts install and use the plugin, which version they're on, and whether the plugin loads and its MCP servers respond without errors.

The **Usage** tab covers a period you choose, up to 90 days, and you can export the figures as CSV. It shows these groups of figures:

* **Reach**: installs, active accounts, and retention, with installs broken out by surface and by where the install came from, such as the **Discover** tab
* **Versions**: the share of accounts on each version
* **Components**: how often each skill, command, agent, hook, and MCP server is used
* **Quality**: load errors by Claude Code version, and tool calls, error rate, and latency for each MCP server
* **Directory funnel**: listing views, install clicks, and installs

Figures are computed once a day in UTC, and the tab shows the date the data runs through. Until usage is recorded for your plugin, the tab is marked **Preview** and shows sample numbers.

For a connector, [Manage your directory listing](/docs/connectors/building/managing-your-listing#server-health-and-usage-metrics) covers the health badge and usage metrics.

## Directory listing URLs are permanent

Your directory slug is fixed after publication. It determines your connector's permanent listing URL:

```text theme={null}
https://claude.ai/directory/connectors/SLUG
```

Share the listing URL from your own documentation or a **Connect to Claude** button to send users directly to your listing. You can change display names via the dashboard, but you can't change the URL slug.

## Delist a connector or plugin

You delist a plugin from the developer portal and a connector by email:

* **To remove a plugin listing:** open the plugin in the developer portal and select **Delist plugin** from the plugin's menu or its **Settings** tab
* **To bring a plugin listing back:** select **Relist plugin** on the **Settings** tab, which asks the directory to restore the listing
* **To remove a connector from the directory:** email `mcp-review@anthropic.com`

## Next steps

* [Manage your directory listing](/docs/connectors/building/managing-your-listing): for a connector, check submission status and health and usage metrics, and edit the listing
* [Connector verification](/docs/connectors/verification#list-your-own-connector): see how a listing becomes Verified and what each label means to people installing it