# Authentication for connectors
Source: https://claude.com/docs/connectors/building/authentication

Meet Claude's OAuth requirements for remote MCP servers: supported authentication types, client registration, discovery, callback URLs, and token refresh.

A remote MCP server can let Claude in one of three ways:

* **OAuth 2.0**: each user signs in to your service with their own account when they connect
* **A static credential**: Claude sends an API key or bearer token in a request header on every call. On a custom connector, the person who adds the connector enters it once
* **No authentication**: the server accepts requests from anyone who has its URL

This page is for developers building a remote MCP server that people use in Claude. The same authentication infrastructure backs claude.ai, Claude Desktop, Claude mobile, Claude Code, and Cowork, so the requirements here apply to all of them.

If you already know MCP authorization, these are the places where Claude's OAuth client is stricter or more specific than the specification:

* A `401` is required to start sign-in, and Claude ignores a `WWW-Authenticate` header on a `200` response, as [Serve discovery metadata](#serve-discovery-metadata) describes
* Claude uses only the first entry in your metadata's `authorization_servers` list, as [Serve discovery metadata](#serve-discovery-metadata) describes
* Claude normally uses a Client ID Metadata Document only when your authorization server metadata advertises both values in [DCR and CIMD details](#dcr-and-cimd-details), and otherwise falls back to DCR
* Claude Code's loopback redirect needs a port-agnostic match for `localhost` as well as `127.0.0.1`, as [Callback URLs](#callback-urls) describes
* Claude gives your discovery, registration, and token endpoints 10 seconds to respond and refresh requests 30 seconds, as [Endpoint latency](#endpoint-latency) describes
* A machine-to-machine `client_credentials` grant isn't supported, and [Anthropic-held client credentials](#anthropic-held-client-credentials) are the consent-gated alternative

> [!NOTE]
>
> These cases are covered on other pages:
>
> * **Offering some tools without the user's account**: see [Lazy authentication](/docs/connectors/building/lazy-authentication) to let people use those right away and sign in only when Claude reaches a tool that needs their account
> * **Connecting an organization's users without a consent screen (auto-connect)**: see [Enterprise Managed Auth](/docs/connectors/building/enterprise-managed-auth)
> * **Letting people sign up with their Claude account while they connect**: see [Add Claude as a sign-in option](/docs/connectors/building/sign-in-with-claude)

Use this page to [pick an authentication type](#supported-authentication-types), [register Claude as an OAuth client](#register-claude-as-an-oauth-client), [make discovery and redirects work](#oauth-discovery-and-redirect-uris), and [meet the token endpoint requirements](#token-endpoint-requirements).

## Supported authentication types

Claude supports the following authentication types for remote MCP servers.

| Type | Description | Availability |
| - | - | - |
| `oauth_dcr` | OAuth 2.0 with Dynamic Client Registration ([RFC 7591](https://www.rfc-editor.org/rfc/rfc7591)) | Supported by default |
| `oauth_cimd` | OAuth 2.0 with [Client ID Metadata Document](https://modelcontextprotocol.io/specification/2025-11-25/basic/authorization#client-id-metadata-documents) | Supported by default |
| `oauth_anthropic_creds` | OAuth 2.0 with [Anthropic-held client credentials](#anthropic-held-client-credentials) | Supported. [Enter the client in the developer portal](#enter-your-oauth-client-in-the-developer-portal) |
| `custom_connection` | Custom URL or OAuth client credentials [entered at connection time](#credentials-entered-at-connection-time) | Contact `mcp-review@anthropic.com` |
| `static_headers` | Fixed credential (API key or bearer token) sent as a request header. On a custom connector, the person adding the connector enters it | Custom connectors on Free, Pro, Max, Ultra, Team, and Enterprise plans |
| `none` | No authentication (authless server) | Supported by default. To leave some tools open and require sign-in for others, see [Lazy authentication](/docs/connectors/building/lazy-authentication) |

If your server URL varies per customer, read [Servers with per-customer URLs](#servers-with-per-customer-urls) before you pick a type.

### Static credentials in request headers

With a static credential, Claude sends an API key or bearer token in a request header on every call. Custom connectors can use it on Free, Pro, Max, Ultra, Team, and Enterprise plans, and the person who adds the connector enters the credential once. On Team and Enterprise plans, an Owner adds the connector and enters the credential for everyone in the organization. If your server uses it:

* **Read the credential from a request header**: standard authentication header names such as `authorization`, `x-api-key`, and `x-auth-token` work for every connector. If you need a different header name, Anthropic has to approve it, so ask `mcp-review@anthropic.com` first
* **Never accept it in the URL**: don't read tokens from query parameters such as `?token=` or `?apiKey=`. URLs end up in server logs, proxies, and browser history, and the MCP authorization specification [prohibits access tokens in the query string](https://modelcontextprotocol.io/specification/2025-11-25/basic/authorization#token-requirements)
* **Don't use it to identify the user**: on Team and Enterprise plans, every member's requests carry the same key. If your tools need to act as the individual user, use OAuth instead
* **Tell the people who add your connector what to enter**: document the header name and where they get the key. [Authenticate with request headers](/docs/connectors/custom/add-unlisted#authenticate-with-request-headers) shows what they see when adding the connector

### Servers with per-customer URLs

The submission portal's **Connection** step asks how users reach your server, and you pick one of these options:

* **Universal URL**: every user connects to the same URL
* **Multiple URLs**: you list a fixed set of labeled URLs, such as one per region, and users pick one when they connect
* **URL pattern**: you give an anchored regular expression that every customer's URL must match, such as `^https://[a-z0-9-]+\.mcp\.example\.com/mcp$`. Each user enters their own URL when they connect, and Claude accepts it only if it matches. Keep the host part of the pattern lowercase, because Claude lowercases the host of the URL the user enters before checking it

You can choose any option under **Users connect to different URLs**, such as **Multiple URLs** or a **URL pattern**, in a new submission. A listing that uses one can be published only once it has the **Verified** label, and its review takes longer.

You choose the URL option and the authentication type separately, but the URL option limits which authentication types work. The table shows which combinations work. For request headers (`static_headers`) on a listing, including one with a URL pattern, see [Which credentials Claude uses when several are set](#which-credentials-claude-uses-when-several-are-set).

| Type | Universal URL | Multiple URLs | URL pattern |
| - | - | - | - |
| `oauth_dcr` | Yes | Yes | Yes |
| `oauth_cimd` | Yes | Yes | Yes |
| `oauth_anthropic_creds` | Yes | Yes | No |
| `custom_connection` | Yes | No | Yes |
| `none` | Yes | Yes | Yes |

For a URL pattern, use these authentication types in order of preference:

1. Client ID Metadata Document (CIMD). Every customer's authorization server must advertise both CIMD values listed in [DCR and CIMD details](#dcr-and-cimd-details).
2. [Dynamic Client Registration](#dcr-and-cimd-details) (DCR). Every customer's authorization server must expose a `registration_endpoint`.
3. [Credentials entered at connection time](#credentials-entered-at-connection-time), if your customers' authorization servers support neither. Each customer then has to create an OAuth client for Claude themselves.

## Register Claude as an OAuth client

For the OAuth types, Claude needs a client identity at your authorization server. Claude can register itself through DCR or identify itself with a CIMD, Anthropic can hold a client you create, or each customer can enter their own client when they connect.

### DCR and CIMD details

If your authorization server doesn't support DCR, meaning it exposes no `registration_endpoint`, you have these options:

* Expose a `registration_endpoint`
* Support CIMD instead. Claude normally selects CIMD only when your authorization server metadata advertises both `"client_id_metadata_document_supported": true` and `"none"` in `token_endpoint_auth_methods_supported`, and otherwise falls back to DCR. The second value is required because Claude's CIMD client authenticates as a public client at your token endpoint in that case. If your metadata lists `private_key_jwt`, Claude can instead present a second metadata document, whose URL ends in `/confidential_client`, and authenticate with a signed client assertion. On [Enterprise Managed Auth](/docs/connectors/building/enterprise-managed-auth) exchanges it can do this even when `"none"` isn't listed, and on other sign-ins only for some servers. See [lazy authentication](/docs/connectors/building/lazy-authentication#identify-claude-with-a-client-id-metadata-document) for a worked CIMD example
* Switch to `oauth_anthropic_creds`, if your listing doesn't use a URL pattern

If your server URL varies per customer and DCR isn't available, CIMD is the recommended path. Every customer's authorization server must advertise both CIMD values. Otherwise Claude normally falls back to DCR for that customer, which needs a `registration_endpoint`.

For servers expecting high traffic from the directory, prefer CIMD or `oauth_anthropic_creds` over DCR. DCR causes Claude to register a new client on every fresh connection, which can result in very large numbers of registered clients on your authorization server. CIMD and Anthropic-held credentials avoid the registration call entirely.

### Anthropic-held client credentials

With `oauth_anthropic_creds`, you create an OAuth client for Claude in your authorization server and enter its client ID and secret in the developer portal. Anthropic uses the credentials only for token exchange on behalf of consenting users. Users still go through your standard OAuth consent screen when they connect. A machine-to-machine `client_credentials` grant, where a token is issued with no user, isn't supported.

A listing can use Anthropic-held client credentials whether it's labeled **Community** or **Verified**. The credentials are tied to exact server URLs, so they can't be used with a [URL pattern](#servers-with-per-customer-urls), where each customer enters their own URL.

Before you enter the client in the portal:

* **Create a confidential client**: create a client ID and secret for Claude in your authorization server, and register the redirect URI `https://claude.ai/api/mcp/auth_callback`
* **Plan for Claude Code separately**: claude.ai on the web, Desktop, mobile, and Cowork share this client. Claude Code doesn't use it, and instead uses its own Client ID Metadata Document and a loopback redirect, as [Callback URLs](#callback-urls) describes

### Enter your OAuth client in the developer portal

If your listing uses Anthropic-held client credentials, enter your OAuth client in the **How users authenticate** section when you [submit your connector](/docs/connectors/building/submission):

1. Under **Authentication requirement**, select **Always required** or **Required when the server asks**.
2. Under **Authentication methods**, find the **OAuth sign-in** card. If there's none, click **Add OAuth sign-in**.
3. Under **OAuth client**, select **Anthropic-held client credentials** and enter your client ID in the **Client ID** field.
4. Under **Client secret**, select **Anthropic holds a client secret** and enter the secret.

When you submit, the portal stores the secret and doesn't show it again. If you reload the page before you submit, enter the secret again. Once your listing is published, Claude uses the client for new connections, except in the cases that [Which credentials Claude uses when several are set](#which-credentials-claude-uses-when-several-are-set) describes.

To change the client later, open your listing's submission detail page in the [developer portal](https://claude.ai/directory/manage), go to **Connection & authentication**, and click **Edit authentication** or **Author authentication**, whichever the section shows. On a published listing:

* **A new client ID waits for a reviewer**: keep your old client working on your authorization server, because people who connected earlier signed in with it
* **Switching from another sign-in method needs Anthropic**: email `directory@anthropic.com` with your listing's name and its exact server URLs, then save the change once Anthropic confirms. Don't put the secret in the email

### Which credentials Claude uses when several are set

For a directory listing where Anthropic holds your client secret, the client Claude signs users in with can come from three places:

* **The user's organization**: a client that an admin in the user's organization entered for your server's URL, such as when adding your server as a custom connector
* **You**: the client you entered in the developer portal
* **Anthropic**: a client that Anthropic set up for your server's URL

For new connections, Claude checks them in that order and uses the first one it finds. If the organization's or Anthropic's client has a different client ID from your listing's, sign-in fails instead of moving on to the next one.

These cases change which client is used, or whether you can save yours:

* **Some connections, such as older ones**: these don't use the client you entered. They use the organization's or Anthropic's client if either exists, and otherwise your server's own [DCR or CIMD](#dcr-and-cimd-details) registration. If there's no such client and your server supports neither, sign-in fails for those connections
* **A client Anthropic already holds**: if Anthropic holds a client for any of your listing's URLs, you can't save your client secret or request header values on a published listing. You can save them once Anthropic removes its client or checks your listing again. On a listing that isn't published yet, you can save them, but the listing can't go live until Anthropic checks it. In either case, email `directory@anthropic.com` with your listing's name and its exact server URLs, and don't put the secret in the email
* **Custom connectors**: a custom connector that someone adds with your server's URL never uses the client secret you entered in the portal
* **Enterprise Managed Auth sign-ins**: these don't use the client you entered in the developer portal. For how to register Claude for those sign-ins, see [Enterprise Managed Auth prerequisites](/docs/connectors/building/enterprise-managed-auth#prerequisites)

For each request header on your listing, select the **Anthropic holds one shared value** checkbox in the developer portal to enter one value yourself that every organization uses. Leave it unchecked so each person who adds your connector enters their own value. You can't select the checkbox on a listing with a [URL pattern](#servers-with-per-customer-urls). Header values come only from you or from the people who add your connector, never from Anthropic.

### Credentials entered at connection time

`custom_connection` asks each customer for the OAuth client that Claude should use, instead of Claude registering one or Anthropic holding one.

Each customer must be able to create an OAuth client in your product, which usually means an administrator sets up the connector for their organization. If your customers can't create OAuth clients, use CIMD or DCR instead.

When a user adds your connector, Claude shows a form with these fields:

* **Server URL**, if your listing uses a URL pattern. Claude accepts the URL only if it matches the pattern
* **OAuth client ID** and **OAuth client secret**. You choose which of the two to ask for, and whether each is required or optional

The form links to pages you supply: one for where the customer finds their server URL, and one for how they get the credentials. The credentials page must explain how a customer creates an OAuth client for Claude in your product and registers the redirect URI `https://claude.ai/api/mcp/auth_callback`.

If a user leaves an optional client secret blank, Claude uses the client ID as a public client. If a user leaves an optional client ID blank, Claude falls back to its standard order: Anthropic-held credentials for that URL if Anthropic holds any, then CIMD, then DCR. See [DCR and CIMD details](#dcr-and-cimd-details).

If you later stop asking for credentials, connections already made with user-entered credentials keep using them, and an organization keeps the form until no one in it still has the connector.

To use this flow, email `mcp-review@anthropic.com` with which fields you need, whether each is required, and the page each one should link to.

### PKCE and requested scopes

Claude includes a [PKCE](https://datatracker.ietf.org/doc/html/rfc7636) `code_challenge` with `code_challenge_method=S256` on every authorization request, regardless of which registration mechanism it uses. Your authorization server must support S256 PKCE. The [MCP authorization spec](https://modelcontextprotocol.io/specification/2025-11-25/basic/authorization#authorization-code-protection) also requires it to advertise `"code_challenge_methods_supported": ["S256"]` in its metadata so spec-compliant clients can verify support before starting the flow.

To control which scopes Claude requests, include a `scope` parameter in the `WWW-Authenticate` header on your `401` response. If you don't, Claude requests the scopes your protected resource metadata advertises in `scopes_supported`. Claude also appends `offline_access` when your authorization server metadata lists it in `scopes_supported`, to obtain a refresh token. See [lazy authentication](/docs/connectors/building/lazy-authentication#answer-a-protected-call-with-401-before-the-mcp-sdk-runs) for the canonical `401` shape.

## OAuth discovery and redirect URIs

Claude finds your authorization server by reading your protected resource metadata, then sends the user back to a redirect URI that depends on which Claude surface they're using. Both steps have requirements your server and authorization server must meet.

### Serve discovery metadata

Claude locates your authorization server through your [protected resource metadata](https://www.rfc-editor.org/rfc/rfc9728) document, and the authorization server it names can be on a different host from your MCP server. For Claude to find and use that document:

* **Return `401` with a `resource_metadata` pointer**: answer unauthenticated requests with a `401` whose `WWW-Authenticate` header points at the document
* **Make `resource` match your MCP server URL exactly**: the document's `resource` field must equal the URL as the user enters it in Claude, including any path component
* **List your primary issuer first**: the document's `authorization_servers` field must list your authorization server's issuer URL. If you list more than one, Claude uses the first entry and doesn't fall back to later entries
* **Serve authorization server metadata Claude can reach**: your authorization server must serve its own discovery metadata, either [RFC 8414](https://www.rfc-editor.org/rfc/rfc8414) authorization server metadata or [OpenID Connect Discovery 1.0](https://openid.net/specs/openid-connect-discovery-1_0.html), at its `/.well-known/` paths. That host must also be reachable from Anthropic's [published egress range](https://platform.claude.com/docs/en/api/ip-addresses). Discovery requests to the authorization server come from the same IP range as requests to your MCP server, so a WAF in front of your identity provider can break the flow even when your MCP server is reachable

The `401` response carries the pointer in its `WWW-Authenticate` header. This is the same handshake described in [Answer a protected call with 401 before the MCP SDK runs](/docs/connectors/building/lazy-authentication#answer-a-protected-call-with-401-before-the-mcp-sdk-runs):

```http theme={null}
HTTP/1.1 401 Unauthorized
WWW-Authenticate: Bearer resource_metadata="https://mcp.example.com/.well-known/oauth-protected-resource"
```

The `401` status is required, because Claude doesn't honor a `WWW-Authenticate` header on a `200` response. The `resource_metadata` URL doesn't have to be on the MCP server's origin. It can be any HTTPS location that serves the JSON document, which makes this the most reliable path on serverless or edge platforms that only route requests under a path prefix and can't serve `/.well-known/*` at the root.

If your `401` doesn't include a `resource_metadata` pointer, Claude can still infer the metadata location by probing your MCP server's origin: `/.well-known/oauth-protected-resource/<your-mcp-path>` first, then `/.well-known/oauth-protected-resource`. Treat this as a fallback, because it works only when your platform serves `/.well-known/*` paths.

> [!NOTE]
>
> If your authorization server is Microsoft Entra ID, you must also register the MCP server URL as an Application ID URI on your Entra app registration, or the token request fails with `AADSTS9010010`. See [Microsoft Entra ID rejects the resource value](/docs/connectors/building/troubleshooting#microsoft-entra-id-rejects-the-resource-value) for the steps.

If you control both hosts, an alternative is to serve the MCP endpoint and the authorization server behind a single custom domain that can route both `/.well-known/*` and your MCP path.

> [!TIP]
>
> A common symptom of a discovery failure is that your MCP server receives the initial request but your authorization server sees no traffic at all. That happens when neither path works: there's no `WWW-Authenticate: Bearer resource_metadata=…` header on your `401`, and the well-known paths on your MCP server's origin return `404`. With no metadata to read, Claude never learns where your authorization server is, and the connection fails with "Couldn't reach the MCP server." See [troubleshooting](/docs/connectors/building/troubleshooting) for the full diagnostic flow.

### Callback URLs

The redirect URI Claude sends depends on which surface the user connects from: the hosted Claude apps use one fixed callback URL and Claude Code uses a loopback redirect. Your authorization server must accept both.

For the hosted Claude apps, which are claude.ai on the web, Desktop, mobile, and Cowork, register exactly this redirect URI:

```text theme={null}
https://claude.ai/api/mcp/auth_callback
```

For Claude Code, accept a loopback redirect on any port. Claude Code is a native client and uses an [RFC 8252](https://datatracker.ietf.org/doc/html/rfc8252) loopback redirect on an ephemeral port that varies per session, such as:

```text theme={null}
http://localhost:3118/callback
```

Claude Code declares `http://localhost/callback` and `http://127.0.0.1/callback` in its [Client ID Metadata Document](https://claude.ai/oauth/claude-code-client-metadata), so match both with the port component ignored. [RFC 8252 section 7.3](https://datatracker.ietf.org/doc/html/rfc8252#section-7.3) requires this for the IP-literal form (`127.0.0.1`). Apply the same port-agnostic match to `localhost` so Claude Code works, even though RFC 8252 section 8.3 discourages `localhost`. See [lazy authentication](/docs/connectors/building/lazy-authentication#match-loopback-redirect-uris-without-the-port) for implementation details.

On your consent screen, display the redirect URI's hostname clearly. The [MCP authorization spec](https://modelcontextprotocol.io/specification/2025-11-25/basic/authorization#localhost-redirect-uri-risks) requires this and recommends an extra warning when the only registered redirect URIs are loopback addresses, because any local process can bind a port and claim to be the client.

## Token endpoint requirements

Your token endpoint handles Claude's initial code exchange and every later refresh, and Claude enforces response-time limits on it and on your other OAuth endpoints.

### Token refresh

Claude refreshes tokens reactively on a `401` response, and proactively up to five minutes before the stored expiry. To avoid refresh failures:

* Return RFC 6749-compliant error codes when a refresh token is no longer valid: `invalid_grant`, not `invalid_request` or a custom code
* Rotate refresh tokens for public-client connections. DCR registers Claude as a public client, and CIMD normally does too. The [MCP authorization spec](https://modelcontextprotocol.io/specification/2025-11-25/basic/authorization#token-theft) adopts OAuth 2.1's requirement to rotate or sender-constrain refresh tokens for public clients. If you rotate, return the new refresh token in the same response that invalidates the old one

Your `/token` endpoint must accept `Content-Type: application/x-www-form-urlencoded` per [RFC 6749 section 4.1.3](https://www.rfc-editor.org/rfc/rfc6749#section-4.1.3). Claude sends both the initial token exchange and refresh requests with this content type. Some web frameworks default to JSON-only body parsing, so if your endpoint returns `415 Unsupported Media Type`, register a form-urlencoded body parser. Dynamic client registration at `/register` uses `application/json` per [RFC 7591 section 3.1](https://www.rfc-editor.org/rfc/rfc7591#section-3.1), so don't assume the same parser works for both.

### Endpoint latency

Claude waits up to 10 seconds for a response from your OAuth discovery, registration, and token endpoints, and up to 30 seconds for refresh token requests. If no response arrives within that window, Claude treats the flow as a failure, even if your server eventually completes the request. Aim well under these limits. A token endpoint that takes several seconds to respond produces intermittent connection failures for users.

If your token endpoint depends on slow downstream calls, return the HTTP response headers and body without buffering behind upstream work, and check that any reverse proxy, API gateway, or WAF in front of the endpoint isn't holding the response.

## Enterprise and custom connector authentication

You don't need a separate OAuth application for each enterprise customer, but a customer's organization can supply its own OAuth client or connect its users without a consent screen.

### Enterprise authentication

Unless your listing asks for credentials at connection time, enterprise customers connect through the same OAuth application as everyone else. Scope what each user can reach with your service's own per-user permissions rather than with a per-tenant OAuth app. These cases work differently:

* **Auto-connect**: an organization can connect its users with an identity assertion signed by its identity provider or by Claude instead of an interactive OAuth consent step. See [Enterprise Managed Auth](/docs/connectors/building/enterprise-managed-auth) for what your authorization server needs to support
* **Customer-supplied OAuth client**: a listing that asks for [credentials entered at connection time](#credentials-entered-at-connection-time) has each customer supply its own OAuth client, and an administrator who adds your server as a [custom connector](#custom-connectors) can enter one too

### Custom connectors

When a customer adds your server by URL as a custom connector, Claude identifies itself to your authorization server in one of three ways: with the Client ID Metadata Document that Anthropic hosts for it, through Dynamic Client Registration, or with an OAuth client ID the customer registered with you and enters in the dialog. [Choose authentication settings](/docs/connectors/custom/add-unlisted#choose-authentication-settings) shows the dialog the customer sees. On your side:

* **Support CIMD or DCR**: customers can then connect without registering a client with you first. See [DCR and CIMD details](#dcr-and-cimd-details) for what each needs from your authorization server
* **Require a client secret only for confidential clients**: the secret is optional in the dialog, so customers need one only if your authorization server requires confidential-client authentication
* **Use request headers for a fixed API key or token**: for servers that authenticate with a fixed credential rather than OAuth, request header authentication (`static_headers`) is available on Free, Pro, Max, Ultra, Team, and Enterprise plans. See [Supported authentication types](#supported-authentication-types) and [Authenticate with request headers](/docs/connectors/custom/add-unlisted#authenticate-with-request-headers) for what customers see when they add your server

## Network reference

If you need to allowlist Anthropic for conditional access or firewall rules, see [Anthropic's list of outbound IP addresses](https://platform.claude.com/docs/en/api/ip-addresses#outbound-ip-addresses).

## Next steps

* [Lazy authentication](/docs/connectors/building/lazy-authentication): let people use the tools that don't need their account right away, and ask them to sign in only when Claude reaches one that does
* [Enterprise Managed Auth](/docs/connectors/building/enterprise-managed-auth): support auto-connect by accepting identity assertions from a customer's identity provider or from Claude instead of an interactive consent step
* [Test your connector](/docs/connectors/building/testing): add your server as a custom connector and exercise the auth flow
* [Troubleshoot your connector](/docs/connectors/building/troubleshooting): diagnose "Couldn't reach the MCP server" and "Authorization with the MCP server failed"