# Directory connectors vs custom connectors
Source: https://claude.com/docs/connectors/building/directory-vs-custom

Compare directory-listed and custom connectors: Anthropic review, in-product discovery, install links, Suggested Connectors, and per-tenant URL listings.

A directory connector is an MCP server listed in Anthropic's directory after review, and a custom connector is one that a user or an organization Owner adds to Claude by entering its URL. Both run on the same MCP infrastructure, with the same transport and authentication. They differ in review, discoverability, distribution, and some features, such as [file transfers](/docs/connectors/building/files).

This page is for developers deciding whether to list a server in the directory, distribute it as a custom connector, or do both. It compares the two, shows the install link each one gets, and covers listing patterns for enterprise and multi-tenant servers.

> [!NOTE]
>
> If you want to know what directory and custom connectors look like to a Claude user, including the Verified and Community labels, see [connector verification](/docs/connectors/verification).

## Compare directory and custom connectors

Directory and custom connectors differ in what surrounds the runtime: who reviews the server, how users find it, and which Anthropic-side features it can use.

| | Directory connector | Custom connector |
| - | - | - |
| **Runtime** | Same | Same, but plan for an MCP App's views to [lose some device features](/docs/connectors/building/mcp-apps/embedded-sites#device-features-in-views-that-embed-sites) |
| **Anthropic review** | Yes | No |
| **In-product discovery** | Browse, search, Suggested Connectors | None |
| **Distribution** | [Directory link](#share-an-install-link) | [Install link](#share-an-install-link) or manual URL entry |
| **Anthropic-held client credentials** | Available | Not available |
| **[External link](/docs/connectors/building/mcp-apps/external-links) confirmation** | Can allowlist destinations to skip the modal | Can't allowlist destinations |
| **[Websites embedded](/docs/connectors/building/mcp-apps/embedded-sites) in an MCP App** | Load only if the listing is Verified and allows their origins | Where available, load only after the person allows them in a conversation |
| **[Entry points](/docs/connectors/building/mcp-apps/entry-points) for an MCP App** | Where available, only under a Verified listing | Where available, no listing needed |
| **[File transfers](/docs/connectors/building/files)** | Where available, for a listing that meets the [requirements](/docs/connectors/building/files#requirements-for-file-transfers) | Not available |
| **Appears as** | Named card with logo | Labeled as custom |

## Share an install link

Both directory and custom connectors have a URL you can share from your own documentation, a **Connect to Claude** button, or an onboarding email.

### Directory connector listing URL

After publication, your connector has a permanent listing URL based on its slug:

```text theme={null}
https://claude.ai/directory/connectors/SLUG
```

For example, `https://claude.ai/directory/connectors/dovetail` opens the Dovetail listing with its description and screenshots. You receive your slug when your submission is approved, and it [can't change afterward](/docs/connectors/building/after-publishing#directory-listing-urls-are-permanent).

### Custom connector install link

For a connector that isn't in the directory, link to the **Add custom connector** dialog with the name and URL prefilled:

```text theme={null}
https://claude.ai/customize/connectors?modal=add-custom-connector&connectorName=NAME&connectorUrl=ENCODED_URL
```

The link takes these query parameters:

| Parameter | Description |
| - | - |
| `modal` | Must be `add-custom-connector` |
| `connectorName` | Display name shown to the user |
| `connectorUrl` | Your MCP server URL, [percent-encoded](https://developer.mozilla.org/en-US/docs/Glossary/Percent-encoding) |

For example, an install link for a server at `https://mcp.example.com/` looks like this:

```text theme={null}
https://claude.ai/customize/connectors?modal=add-custom-connector&connectorName=Example&connectorUrl=https%3A%2F%2Fmcp.example.com%2F
```

When a user follows the link, claude.ai opens the dialog with the name and URL prefilled and shows a notice that the values came from an external link. The user reviews the values and confirms before anything is added. A signed-out user is prompted to sign in first and then sees the prefilled dialog.

> [!NOTE]
>
> Install links only prefill the form. They don't bypass review by the user, and they don't grant your server any permissions the user hasn't confirmed.

Organization Owners can use the same parameters on the admin path to prefill the org-wide connector dialog:

```text theme={null}
https://claude.ai/admin-settings/connectors?modal=add-custom-connector&connectorName=NAME&connectorUrl=ENCODED_URL
```

## Understand how listing affects discovery

Only a directory listing makes your connector discoverable inside Claude. Listings elsewhere, including the open MCP Registry, don't.

### Suggested Connectors

Directory connectors are eligible for Suggested Connectors, which means Claude can recommend your connector in-chat when it's relevant to the user's task. Custom connectors are never suggested. Every directory entry is automatically eligible, and there is no separate opt-in.

### The MCP Registry and the Anthropic Directory

The Anthropic Directory is independent of the open [MCP Registry](https://registry.modelcontextprotocol.io) and the `modelcontextprotocol/servers` GitHub repository. Publishing to those doesn't surface your server in Claude. Submit through the [directory submission form](/docs/connectors/building/submission) to appear in Claude products.

## Listing patterns for enterprise and multi-tenant servers

A single directory listing can still serve customers who need elevated permissions or their own server URL.

### Offer a listing and a custom connector

A supported pattern is to list a connector in the directory with safe, broadly applicable defaults, and provide enterprise customers a separate URL to add as a custom connector with elevated permissions or tenant-specific configuration. Claude treats that URL as a custom connector, so it can [mark the connector's open MCP Apps **Unverified**](/docs/connectors/building/testing#test-in-claude-as-a-custom-connector). Document both paths in your own product docs.

### Per-tenant URLs

If your server URL varies per tenant, such as `{tenant}.mcp.example.com`, submit one directory listing with a URL pattern. Each user enters their own URL when they connect. A listing with a URL pattern can be published only once it has the **Verified** label. See [Servers with per-customer URLs](/docs/connectors/building/authentication#servers-with-per-customer-urls) for how this choice limits your authentication options. Claude [doesn't transfer files](/docs/connectors/building/files#requirements-for-file-transfers) for a listing with a URL pattern.

## Next steps

* [Authentication for connectors](/docs/connectors/building/authentication): the authentication types available to directory and custom connectors
* [Publish to the directory](/docs/directory/publish): who can submit, what review involves, and where to start
* [Add a connector by URL](/docs/connectors/custom/add-unlisted#add-a-connector-by-url): how users and Owners add a custom connector by URL