# Ask the user for input with MCP elicitation
Source: https://claude.com/docs/connectors/building/elicitation

MCP elicitation in Claude: where Claude shows form and link requests from your connector, the specification version to target, and the limits.

Elicitation is the part of the Model Context Protocol (MCP) that lets your server ask the person using Claude for input during a tool call. A request is either a form, which Claude builds from a schema you send, or a link, which the person opens in their browser.

This page is for developers whose remote MCP server needs something the person has to supply. To send a request and handle the answer safely, follow [Elicitation](https://modelcontextprotocol.io/specification/2026-07-28/client/elicitation) and [multi round-trip requests](https://modelcontextprotocol.io/specification/2026-07-28/basic/patterns/mrtr) in the MCP specification. Then design for what is specific to Claude. Everything here applies to specification version 2026-07-28.

> [!NOTE]
>
> If you want people to sign in to your own server, see [Authentication for connectors](/docs/connectors/building/authentication).

## Specification version to target

Target specification version [2026-07-28](https://modelcontextprotocol.io/specification/2026-07-28/changelog), and keep serving older versions from the same endpoint. Some Claude connections use the older `initialize` handshake without asking first, and a server that speaks 2026-07-28 alone can't answer them.

* **How Claude picks the version**: Claude asks your server which versions it supports with [`server/discover`](https://modelcontextprotocol.io/specification/2026-07-28/server/discover). Answer within a second or two and list `2026-07-28` in `supportedVersions`. Otherwise, Claude uses `initialize`
* **What older versions get**: on 2025-11-25 and earlier, don't rely on forms or links in Claude
* **SDK**: `@modelcontextprotocol/sdk` 1.x, which [Build your first MCP server for Claude](/docs/connectors/building/quickstart) installs, stops at 2025-11-25. Use `@modelcontextprotocol/server` 2.x or Python `mcp` 2.x

## Check what each call declares

On specification version 2026-07-28, Claude states on each call which kinds of request it can take, in `params._meta["io.modelcontextprotocol/clientCapabilities"]`. Read it on every `tools/call`, because it can change from one call to the next. If a call declares no `elicitation`, don't ask. Return an ordinary result that says what's missing.

The capability tells you when not to ask. It doesn't promise that a person sees the request, as [Where Claude shows elicitation requests](#where-claude-shows-elicitation-requests) explains.

## Choose between a form and a link

> [!WARNING]
>
> Use a link for anything secret, such as a password or an API key. The MCP specification forbids secrets in a form, and in a chat conversation Claude doesn't mask form fields on screen.

### Design a form request

In a chat conversation, Claude shows the field types that the [specification](https://modelcontextprotocol.io/specification/2026-07-28/client/elicitation) allows. Design for these behaviors in a chat conversation:

* **Checks**: validate every answer on your server. Claude checks `required`, lengths, ranges, item counts, choices, and string formats before it sends an answer
* **Answers**: Claude can leave an empty optional field out of `content`. If the person clears a text field's default, the field can come back as an empty string. An unticked checkbox can come back `false`. Treat `false` and a missing boolean as no. Don't put a boolean field in `required`, because Claude doesn't treat it the same way everywhere
* **Other types**: Claude can refuse a form with a type or string format that the specification doesn't allow, nested objects included, and the tool call can then fail

### Design a link request

In a chat conversation, Claude shows the URL before the person opens the link. Build the request to these rules:

* **Address**: use `https`, no user name or password, and an ASCII host name with no label that starts with `xn--`
* **Destination**: don't link to an Anthropic site. In a chat conversation, Claude refuses links to claude.ai, claude.com, and some other Anthropic sites
* **Waiting**: when the person continues, Claude sends the tool call again. If the work on your page isn't complete, return a tool error (a result with `isError: true`) that says what is missing. Don't return the same link request again, because the person then sees an identical request with no explanation. An `input_required` result with no `inputRequests` and no [upload targets](/docs/connectors/building/files#return-an-upload-target) isn't a way to wait, because Claude calls again at once and each call uses up a [round](#design-within-the-elicitation-limits)

In a chat conversation, when Claude refuses a link, the person can decline but not continue.

## Where Claude shows elicitation requests

On specification version 2026-07-28, Claude shows forms and links from a remote MCP server in these places:

* Chat conversations in claude.ai on the web and in the Claude desktop and mobile apps, when the call [declares `elicitation`](#check-what-each-call-declares)
* Interactive Claude Code sessions in the terminal and local sessions in the Code tab of the Claude desktop app, for servers [added to Claude Code directly](https://code.claude.com/docs/en/mcp#installing-mcp-servers)
* Local sessions in the Code tab of the Claude desktop app, for servers added to Claude as connectors, when the call declares `elicitation`
* The [Claude Code extension for VS Code](https://code.claude.com/docs/en/vs-code), version 2.1.346 or later&#x20;
* [Claude Code on the web](https://code.claude.com/docs/en/claude-code-on-the-web) at claude.ai/code, for the person who owns the cloud session and has it open
* Cloud sessions in the Code tab of the Claude mobile apps, for the person who owns the session and has it open, if the session runs on infrastructure that Anthropic manages. Don't expect `accept` there for a form with a `date`, `date-time`, or multi-select field. Plan for `decline`, `cancel`, or no second call. The [form and time limits for Claude Code on the web](#elicitation-requests-in-claude-code-on-the-web) apply there too. In the Android app, a cloud session doesn't always show a form or link, so test your request at claude.ai/code
* Threads in [Claude Code projects](https://code.claude.com/docs/en/claude-projects) on the web and in the Claude desktop app, for the person who owns the project and has the thread open, if the thread runs on infrastructure that Anthropic manages. The [form and time limits for Claude Code on the web](#elicitation-requests-in-claude-code-on-the-web) apply there too

Older versions of the mobile apps don't always show a request, so update the app before you test there.

Don't expect these requests in Cowork where it's separate from chat. In non-interactive mode (`claude -p`) and in scheduled or unattended runs, nobody is there to answer. For cloud sessions in the desktop app's Code tab, see [Answer an elicitation request in a cloud session](https://code.claude.com/docs/en/mcp#answer-an-elicitation-request-in-a-cloud-session).

Claude can't always show a request. Your server then sees one of these:

* No `elicitation` capability on the call
* `cancel` or `decline` at once
* `cancel` when the tool call times out
* No second call

Claude can also cancel a request without showing it when earlier requests went unanswered while Claude answered the same message from the person.

After `cancel`, return an ordinary result that says the request wasn't answered, so that Claude can tell the person.

### Elicitation requests in Claude Code on the web

Claude Code on the web differs from a chat conversation, for example in these ways:

* **Forms**: use only the field types, string formats, and schema keywords that the specification allows, and keep to 64 fields and 256 options in a choice. Claude Code on the web can refuse a form that breaks one of these rules
* **Time to answer**: plan for 60 seconds from the start of the tool call, for all requests in the call together. Claude can wait longer, so accept an answer and its `requestState` for at least four minutes after you send a request

## Design within the elicitation limits

One [`input_required`](https://modelcontextprotocol.io/specification/2026-07-28/basic/patterns/mrtr) result and the call that answers it make a round.

The table shows the limits on a request in a chat conversation and what happens past each one.

| Limit | Value in chat | Past the limit |
| - | - | - |
| Time to answer | Plan for 90 seconds | Claude withdraws the request, and your server gets `cancel` or no second call |
| Rounds in one tool call | Keep to nine | The call can fail |
| Requests in one result | Keep to four | Claude can cancel the extra requests or reject the result |
| Requests in one tool call, all rounds together | Keep to 10 | Claude can cancel further requests without showing them |
| Size of one result, with `requestState` | Keep it under 32 KiB | Claude can cancel the request without showing it, or the call can fail |
| Fields in a form | Keep to 64 | Claude can refuse the form or drop the extra fields |
| Length of `message` | Keep to 4,000 characters, shown as one paragraph of plain text | Claude can cut the rest |
| Length of a link | Keep to 8 KiB | Claude refuses the link |

The longest time to answer differs between chat conversations, from about 90 seconds to a little under four minutes. Some conversations have a limit for each answer. Others have a limit on the whole tool call, counted from the start of the call, or have both limits. Your server can't tell which applies, so send requests early in the call, and accept an answer and its `requestState` for at least four minutes after you send a request.

## Next steps

* [Test your connector](/docs/connectors/building/testing): add your server to Claude as a custom connector and watch a real call