# Enterprise Managed Auth for connectors
Source: https://claude.com/docs/connectors/building/enterprise-managed-auth

Let organizations connect their users to your connector automatically. Accept identity assertions from their identity provider or Claude to skip OAuth consent.

> [!NOTE]
>
> Enterprise Managed Auth is available on Claude Team and Enterprise plans. Anthropic marks only [Verified](/docs/connectors/verification#verified) directory listings as supporting it.

Enterprise Managed Auth (EMA) lets organizations connect their users to your MCP server without sending each user through an OAuth consent screen. After an administrator sets it up, Claude connects the organization's users to your connector automatically. Claude calls this feature auto-connect, and the connector directory labels listings marked as supporting it **Auto-connect**.

To support auto-connect:

1. [Accept and validate identity assertions](#authorization-server-requirements) at your authorization server
2. [Let customer administrators register a trusted issuer](#support-customer-administrators)
3. [Add express admin setup](#support-express-admin-setup) (recommended)
4. [Test your implementation](#test-your-implementation)
5. [Declare support on your listing](#launch-checklist)

## Understand how Enterprise Managed Auth works

Claude presents your authorization server with a signed JSON Web Token (JWT) called an identity assertion. Your authorization server validates it and returns an access token. Your MCP server receives the same kind of bearer token it would after the interactive OAuth flow.

![Sequence diagram with three participants: Claude, your authorization server, and your MCP server. The user is already signed in to Claude. 1, Claude sends POST /token to your authorization server with the jwt-bearer grant and the signed JWT assertion. 2, your authorization server checks that iss is an issuer registered for the workspace, fetches that issuer's keys, and verifies the signature. 3, it validates typ, aud, client_id, exp, and jti. 4, it returns an access_token to Claude. 5, Claude sends the tool call to your MCP server with the Bearer access_token. 6, your MCP server returns the tool result to Claude. Requests are solid arrows and responses are dashed arrows.](https://mintcdn.com/claude-ai/hjDGaIW4eX8P8HJ_/images/connectors/enterprise-managed-auth-exchange.svg?fit=max\&auto=format\&n=hjDGaIW4eX8P8HJ_\&q=85\&s=2e78c849cdf08f683293ace1eaa9ba61)

The flow is defined by the [MCP enterprise managed authorization extension](https://modelcontextprotocol.io/extensions/auth/enterprise-managed-authorization), and the identity assertion is based on the [Identity Assertion JWT Authorization Grant (ID-JAG)](https://datatracker.ietf.org/doc/draft-ietf-oauth-identity-assertion-authz-grant/).

### Who issues the identity assertion

Each customer workspace, meaning the customer's tenant in your product, trusts one or more issuers of identity assertions. Each issuer is one of these kinds:

* **Identity provider-issued**: the customer's identity provider issues and signs the assertion under its own issuer URL, for a user who signed in to Claude through the organization's single sign-on (SSO).
* **Claude-issued**: Claude issues and signs the assertion under an issuer URL that belongs to the customer's Claude organization. The URL has the form `https://identity.anthropic.com/issuers/<issuer-id>`, where `<issuer-id>` differs for each Claude organization and isn't the organization's ID.

The token format and the exchange at your token endpoint are the same for both kinds.

Identity provider-issued assertions work with Okta today. If you accept them, build for any identity provider:

* Let each workspace's administrators register their own issuer URL, and don't limit it to Okta domains. Issuer URLs can include a path.
* Get the signing keys through the issuer's discovery document, and run the [same validation checks](#validate-the-identity-assertion) for every issuer.
* Keep provider names out of your setting names and error messages. In your [setup documentation](#provide-setup-documentation), put the general steps first, then a short section for each provider.

## Prerequisites

Before you add Enterprise Managed Auth, make sure that:

* Your MCP server implements [MCP authorization](https://modelcontextprotocol.io/specification/draft/basic/authorization), including Protected Resource Metadata discovery, and meets Claude's [authentication requirements](/docs/connectors/building/authentication).
* Your authorization server registers Claude through a [Client ID Metadata Document](/docs/connectors/building/authentication#dcr-and-cimd-details) or a [client that Anthropic set up for your server's URL](/docs/connectors/building/authentication#which-credentials-claude-uses-when-several-are-set). Dynamic Client Registration (DCR) isn't supported.

Enterprise Managed Auth sign-ins don't use a client ID and secret that you entered in the developer portal. If Claude is registered with you that way, email `mcp-review@anthropic.com` with your listing's name and its exact server URLs, and don't put the secret in the email.

Enterprise Managed Auth works with [lazy authentication](/docs/connectors/building/lazy-authentication) and doesn't apply to authless servers.

### Servers behind an MCP tunnel

Auto-connect works for a server behind an [MCP tunnel](https://platform.claude.com/docs/en/agents-and-tools/mcp-tunnels/overview) only when your authorization server is on the same tunnel. Both `issuer` and `token_endpoint` must use a hostname on the connector's tunnel domain.

These examples are for a connector at `https://docs.abc123.tunnel.anthropic.com/mcp`, whose tunnel domain is `abc123.tunnel.anthropic.com`:

| `issuer` host | `token_endpoint` host | What Claude does |
| - | - | - |
| `docs.abc123.tunnel.anthropic.com` | `docs.abc123.tunnel.anthropic.com` | Signs users in |
| `auth.abc123.tunnel.anthropic.com` | `auth.abc123.tunnel.anthropic.com` | Signs users in |
| `auth.xyz789.tunnel.anthropic.com` | `auth.xyz789.tunnel.anthropic.com` | Refuses the sign-in |
| `auth.abc123.tunnel.anthropic.com` | `auth.example.com` | Refuses the sign-in |
| `auth.example.com` or `auth.example.corp` | Any host | Refuses the sign-in |

In addition to the [authorization server requirements](#authorization-server-requirements), make these changes:

* **Publish tunnel URLs in your metadata**: [route your authorization server through the tunnel](https://platform.claude.com/docs/en/agents-and-tools/mcp-tunnels/claude-enterprise/oauth#route-the-authorization-server-through-the-tunnel), then [publish split metadata](https://platform.claude.com/docs/en/agents-and-tools/mcp-tunnels/claude-enterprise/oauth#publish-split-metadata), with URLs in lowercase and no port. Auto-connect ignores the values under [**Tunnel OAuth configuration**](https://platform.claude.com/docs/en/agents-and-tools/mcp-tunnels/claude-enterprise/oauth#set-the-tunnel-oauth-configuration).
* **Publish the connector's tunnel URL as `resource`**: if your Protected Resource Metadata names an internal hostname, Claude sends the origin of the connector's tunnel URL instead.
* **Allow outbound HTTPS**: your authorization server must reach the issuer (`identity.anthropic.com` or your identity provider) for keys, and `claude.ai` if it uses Claude's Client ID Metadata Document.
* **Register a client for Claude**: accept Claude's [Client ID Metadata Document](/docs/connectors/building/authentication#dcr-and-cimd-details), or create a client for the administrator to enter as [**Your own OAuth client**](/docs/connectors/custom/add-unlisted#choose-authentication-settings). Dynamic Client Registration isn't supported.

## Authorization server requirements

If you use a hosted identity platform, confirm that it supports the JWT bearer grant ([RFC 7523](https://datatracker.ietf.org/doc/html/rfc7523)), runs every check in [Validate the identity assertion](#validate-the-identity-assertion), and can trust an issuer URL that doesn't belong to the customer's identity provider.

**1. Advertise the JWT bearer grant**

Accept `urn:ietf:params:oauth:grant-type:jwt-bearer` at your token endpoint, and list it in `grant_types_supported` in your [authorization server metadata (RFC 8414)](https://datatracker.ietf.org/doc/html/rfc8414). List the ID-JAG grant profile in `authorization_grant_profiles_supported` too:

```json {7,9-11} theme={null}
{
  "issuer": "https://auth.example.com",
  "token_endpoint": "https://auth.example.com/token",
  "grant_types_supported": [
    "authorization_code",
    "refresh_token",
    "urn:ietf:params:oauth:grant-type:jwt-bearer"
  ],
  "authorization_grant_profiles_supported": [
    "urn:ietf:params:oauth:grant-profile:id-jag"
  ]
}
```

Your metadata must also meet these conditions:

* `issuer` matches the URL Claude fetched the metadata from ([RFC 8414 section 3.3](https://datatracker.ietf.org/doc/html/rfc8414#section-3.3))
* `token_endpoint` is on the same registrable domain as `issuer`, such as `https://api.example.com/token` for the issuer `https://www.example.com`

Don't change `issuer` later, even by a trailing slash. A change stops Claude-issued sign-ins for customers who are already set up.

**2. Accept the token request**

Claude sends a form-encoded `POST` to your token endpoint and doesn't follow redirects. This example leaves out client authentication:

```http {5-7} theme={null}
POST /token HTTP/1.1
Host: auth.example.com
Content-Type: application/x-www-form-urlencoded

grant_type=urn:ietf:params:oauth:grant-type:jwt-bearer
&assertion=eyJhbGciOi...
&client_id=your-registered-client-id
&scope=read%20write
&resource=https://mcp.example.com
```

The `client_id` is the client Claude is registered under, which for a Client ID Metadata Document is the document's URL. If that client has a secret or key, require it on this request:

* **Client secret**: accept `client_secret_post`, because Claude sends the secret in the request body.
* **Signed client assertion**: if you use Claude's Client ID Metadata Document and list `private_key_jwt` in `token_endpoint_auth_methods_supported`, Claude uses the client ID `https://claude.ai/oauth/mcp-oauth-client-metadata/confidential_client`. Accept it as well as the public document's URL, and verify the client assertion with the keys at the `jwks_uri` in the `confidential_client` document.

**3. Return an access token**

[Validate the assertion](#validate-the-identity-assertion), [find the user](#find-the-user), and return a standard OAuth token response. Include `expires_in`, and don't issue a refresh token for this grant. Keep issuing refresh tokens in the interactive OAuth flow, which relies on them.

When the access token expires, Claude exchanges a new assertion without any user interaction, so a short lifetime such as one hour works.

When a user is removed from the customer's Claude organization, Claude stops signing Claude-issued assertions for them. Tokens you already issued stay valid, so the lifetime bounds how long that user keeps access.

### Identity assertion claims

This example shows the decoded payload of a Claude-issued assertion:

```json theme={null}
{
  "iss": "https://identity.anthropic.com/issuers/<issuer-id>",
  "sub": "abcdefghijklmnopqrstuvwxyz",
  "email": "alex@example.com",
  "aud": ["https://auth.example.com"],
  "client_id": "your-registered-client-id",
  "resource": "https://mcp.example.com",
  "scope": "read write",
  "aud_tenant": "your-tenant-id",
  "iat": 1790000000,
  "exp": 1790000045,
  "jti": "ABCDEFGHIJKLMNOPQRSTUVWXYZ"
}
```

An identity provider can leave out `email` and `resource`, and set a different lifetime. Either kind of assertion can leave out `scope` and `aud_tenant`. These claims need extra handling:

* **`aud_tenant`**: your ID for the customer's workspace, for when `iss` alone doesn't identify one. Administrators enter it in Claude for Claude-issued assertions, and otherwise in their identity provider if it has the field. Claude doesn't check the value, so use it only to choose the workspace.
* **`client_id`**: for identity provider-issued assertions, the customer's identity provider sets this claim, and it must match the client ID that Claude presents to you. Name that client ID in your [setup documentation](#provide-setup-documentation). Adding or removing `private_key_jwt` can change that client ID and stop these sign-ins until administrators update it, so tell them first.
* **`resource`**: the MCP server the access token is for. In Claude-issued assertions, it's the `resource` from that server's Protected Resource Metadata. If Claude can't fetch that metadata, or the value has a query or names another server, Claude sends the origin of the server's URL. An origin that you don't publish fails the **Resource** check. An identity provider can send an array or a value that the administrator entered. Name your `resource` in your [setup documentation](#provide-setup-documentation), and tell administrators before you start checking the claim.
* **`auth_time`, `amr`, and `acr`**: optional in Claude-issued assertions. `auth_time` is when the identity provider authenticated the user, or otherwise when they signed in to Claude. Claude passes on `amr` and `acr` unchanged from the identity provider, and a missing `amr` doesn't mean the user skipped multi-factor authentication.

### Validate the identity assertion

> [!WARNING]
>
> Use the JWT validation built into your authorization server product, or its vendor's library, rather than writing your own signature verification.

First, find the one workspace the assertion is for. If you use tenant IDs and the assertion carries `aud_tenant`, take the workspace it names. Otherwise, take the workspace that registered `iss`, and reject the assertion if no workspace or more than one did.

Then run these checks in order on every token request. Reject a failed `resource` parameter with `invalid_target` and any other failure with `invalid_grant`:

1. **Issuer**: `iss` is an exact string match for a trusted issuer of that workspace. **Match the entire issuer URL, including its path, not just the host.** Claude issuer URLs differ only in the path, so a prefix or host match admits other customers' users. Check this before you fetch any keys.
2. **Keys**: fetch `<iss>/.well-known/openid-configuration`, confirm that its `issuer` equals `iss`, and fetch the key set from its `jwks_uri`. A Claude issuer's document isn't a full OpenID Connect configuration, so read `issuer` and `jwks_uri` from it yourself. Ignore any key or key URL in the assertion's header, and don't pin a key. Cache keys as the response headers allow, and fetch them again when you see an unknown `kid`.
3. **Signature**: the signature verifies against a key from that key set. Accept ES256 and RS256, and reject every other `alg`, including `none` and HMAC algorithms such as HS256.
4. **Type**: the `typ` header is `oauth-id-jag+jwt`. Check it yourself if your library doesn't.
5. **Audience**: `aud` is your authorization server's `issuer`, exactly as published, as a string or as an array with one element.
6. **Client**: the `client_id` claim equals the `client_id` of this request.
7. **Subject**: a `sub` claim is present.
8. **Time**: `exp` hasn't passed and `iat` isn't in the future. Allow at most 60 seconds of clock skew.
9. **Replay**: accept each `jti` from an issuer once, and remember it until `exp` plus your clock skew. Reject the request if `jti` is missing or you can't check it.
10. **Resource**: each value in the `resource` claim fully matches the `resource` that one of your MCP servers publishes, staging included. The request's `resource` parameter ([RFC 8707](https://www.rfc-editor.org/rfc/rfc8707)) fully matches a server the claim names, or any of your servers if there's no claim. Ignore a trailing slash, host letter case, and a default port. Issue the token only for the parameter's server, or for a server the claim names if there's no parameter. A request with neither passes this check.

### Find the user

Look the user up among the members of the workspace the assertion resolved to, and issue the access token for that workspace only. Choose the lookup by `iss`, where a Claude issuer URL has the exact host `identity.anthropic.com`:

* **Identity provider-issued**: find the user by `iss` and `sub` together. The ID-JAG format requires `sub` to match the subject your product receives when that user signs in through SSO.
* **Claude-issued**: find the user by `email`, not by `sub`, which is opaque and optional to store. Compare the whole address, ignore letter case, and keep dots and plus tags.

A Claude-issued assertion names a current member of the issuer's Claude organization by the address of their Claude account. If no workspace member has that address, reject the request, or create the user only when the workspace has verified the address's domain with your service.

When you reject a valid assertion of either kind because the user isn't a member of the workspace or has no seat in it, return `access_denied` ([ID-JAG section 4.4.3](https://www.ietf.org/archive/id/draft-ietf-oauth-identity-assertion-authz-grant-06.html#section-4.4.3)). Name the cause in `error_description`, which administrators see when they test the connection.

> [!WARNING]
>
> Sign a user in by `email` only when your service has verified that user's email address, or when the address is on an email domain the workspace has verified. An issuer URL isn't a secret, and whoever runs an identity provider can put any address in `email`, so someone can register another customer's issuer URL, or an identity provider of their own, in a workspace they control.

## Support customer administrators

A customer's administrator registers trusted issuers in your admin settings, or from Claude through [express admin setup](#support-express-admin-setup), which is recommended.

### Admin settings in your product

Give each workspace's administrators, and only them, these settings:

* **On or off**: a control that turns Enterprise Managed Auth on or off for the workspace.
* **Trusted issuer URLs**: a field to set and remove them. Require `https`, and allow Claude issuer URLs. Each Claude organization has its own issuer, so allowing more than one helps customers with several organizations.
* **Tenant ID**: your ID for the workspace, if you use one, for them to copy.

### Provide setup documentation

Publish a guide that walks administrators through your [admin settings](#admin-settings-in-your-product), including how to enter a Claude issuer URL. Add its URL to [your directory listing](/docs/connectors/building/managing-your-listing), and Claude shows the link during auto-connect setup.

### Okta Integration Network apps

If your product has an app in the Okta Integration Network, work with Okta to enable Cross App Access (XAA) for it. Without it, customers need to create a custom Okta app for your product.

## Support express admin setup

Express admin setup is optional but recommended. The administrator clicks **Connect** in Claude's auto-connect setup and approves one consent screen. Claude then sends you the issuer URL, and you return your tenant ID if you use one. It works for both kinds of assertion.

### What to build for express admin setup

After your server meets the [authorization server requirements](#authorization-server-requirements), add these:

1. **A new scope**: support `ema_issuer:manage`, which allows turning on Enterprise Managed Auth and setting the trusted issuer for one workspace. List it in `scopes_supported` in your authorization server metadata so that Claude shows the **Connect** button. If you prefer not to advertise it, email `mcp-review@anthropic.com` to have your listing marked instead.
2. **A grant for Claude only**: issue the scope only to the client you registered for Claude or to `https://claude.ai/oauth/mcp-oauth-client-metadata`, plus its `/confidential_client` form if you list `private_key_jwt`. Match the client ID and redirect URI in full. Never grant the scope unasked. To ask that Claude use the `/confidential_client` form for the setup, email `mcp-review@anthropic.com` with your issuer URL. Until Anthropic confirms the change, keep granting the scope to the client Claude uses today.
3. **A consent screen**: name the workspace, say what approval turns on, and let only the workspace's administrators approve.
4. **Your issuer in the redirect**: include `iss` ([RFC 9207](https://www.rfc-editor.org/rfc/rfc9207)), set to your metadata's `issuer`, in every redirect back to Claude. Set `authorization_response_iss_parameter_supported` to `true` in your metadata.
5. **One extra token response field**: return `ema_setup_endpoint`, an `https` URL on the same origin as your issuer, token endpoint, or MCP server. Return no refresh token.
6. **A setup endpoint**: accept a `PUT` with `ema_issuer`, store it as the only trusted issuer of the token's workspace, turn on Enterprise Managed Auth, and return your tenant ID as `aud_tenant` if you use one. Say on the consent screen that approval replaces any current issuers. If you allow several issuers, administrators add the others in your [admin settings](#admin-settings-in-your-product).
7. **Checks on every call**: the token carries the scope, the approver administers the workspace, no other customer's workspace has registered the issuer, and the issuer passes your admin settings checks. Accept Claude issuer URLs, which are `https` URLs with the exact host `identity.anthropic.com` and the path `/issuers/<issuer-id>`. If the workspace has single sign-on set up, also accept the issuer URL of the identity provider account that it signs in through. Refuse any other issuer, even when an administrator approved the request.

### Express admin setup requests

Claude starts with an authorization request for the setup scope:

```http theme={null}
GET /authorize?response_type=code
  &client_id=your-registered-client-id
  &redirect_uri=https://claude.ai/api/mcp/auth_callback
  &scope=ema_issuer:manage
  &resource=https://mcp.example.com
  &state=opaque-value
  &code_challenge=pkce-challenge&code_challenge_method=S256
```

Claude exchanges the code at your token endpoint, and your response names the setup endpoint:

```json {6} theme={null}
{
  "access_token": "setup-access-token",
  "token_type": "Bearer",
  "expires_in": 300,
  "scope": "ema_issuer:manage",
  "ema_setup_endpoint": "https://auth.example.com/ema/trusted-issuer"
}
```

Claude sends the issuer once, without following redirects:

```http theme={null}
PUT /ema/trusted-issuer HTTP/1.1
Host: auth.example.com
Authorization: Bearer setup-access-token
Content-Type: application/json

{"ema_issuer": "https://identity.anthropic.com/issuers/<issuer-id>"}

HTTP/1.1 200 OK
Content-Type: application/json

{"aud_tenant": "your-tenant-id"}
```

To refuse, change nothing and return a `4xx` status with `error` and `error_description`, which Claude shows to the administrator. Use `access_denied` when the user doesn't administer the workspace and `issuer_in_use` when another customer's workspace has registered the issuer.

Claude uses the access token once and doesn't store it. It fills in your tenant ID for Claude-issued assertions. For identity provider-issued assertions, the administrator enters it in their identity provider.

## Test your implementation

While you develop, point Okta's [Cross App Access sandbox](https://xaa.dev) at your authorization server. It tests the JWT bearer grant and metadata discovery without a Claude organization.

Then test end to end from a Claude organization on a Team or Enterprise plan, signed in as an Owner or Primary Owner. Use your company's organization or [create a Team organization](https://support.claude.com/en/articles/9267247-get-started-with-the-team-plan) for testing.

### Choose a test organization

Pick the organization by the kind of assertion you're testing:

* **Claude-issued**: test this first. The organization needs no SSO, verified domain, or identity provider.
* **Identity provider-issued**: use an organization that signs in to Claude through Okta, where you can test both kinds. To create one, get an Okta org from the [Integrator Free Plan](https://developer.okta.com/signup/), then [verify a domain and set up SSO](https://support.claude.com/en/articles/13132885-set-up-single-sign-on-sso) for your Team organization. Give each test user an address on that domain, and sign in to Claude through SSO before you test.

### Add your connector and run the connection test

**1. Add your MCP server as a custom connector**

[Add the connector for the organization](/docs/connectors/custom/add-unlisted#add-the-connector-for-the-organization). If your server is already in the [Connectors Directory](/docs/connectors/directory), use a different URL from your listing's, such as a staging deployment. A connector at your listing's URL shows the **Auto-connect** row only after Anthropic marks your listing as supporting Enterprise Managed Auth or enables it for your organization.

To test at the URL of a published listing before it's marked, add the connector to the organization that owns the listing. Then open the listing in the [developer portal](https://claude.ai/directory/manage). On the **Auto-connect** card, click **Set up auto-connect** next to **Test in your organization** to open the setup.

To test there from another organization, add the custom connector at that URL in an organization that doesn't have your connector from the directory. Then email `mcp-review@anthropic.com` to have Enterprise Managed Auth enabled for it. Include your listing's name, whether you need a tenant ID, and the **Organization ID** from [**Organization settings > Organization and access**](https://claude.ai/admin-settings/organization).

**2. Open the auto-connect setup**

Open the connector, and click **Set up** on the **Auto-connect** row. If the connector has tabs, the row is on the **Configuration** tab. Under **Identity source**, choose **IdP-managed** (identity provider-issued) or **Claude-issued**.

For **IdP-managed**, follow the first step under **Setup guide** to register Claude and your connector in Okta. See Okta's [Cross App Access guide for AI agents](https://developer.okta.com/docs/guides/xaa-agent-to-app/main/) for the Okta Admin Console steps.

**3. Register the issuer in your test workspace**

If you support express admin setup, click **Connect**. If the button doesn't show, check that your metadata lists the `ema_issuer:manage` scope and, if you use Claude's Client ID Metadata Document, lists `none` in `token_endpoint_auth_methods_supported`.

Otherwise, register the issuer URL in your test workspace. For **Claude-issued**, copy the **Issuer URL** that the setup shows, and enter your workspace's ID in **Tenant ID** if you use one.

**4. Run the connection test**

Click **Test connection** under **Connection status**. The test shows which step failed, what Claude sent and received, and the assertion's decoded claims.

### Cases to check before launch

Check that an assertion from a registered issuer signs the right user in, both with `resource` and without it. Then check that your server refuses:

* An `iss` that no workspace registered, including one that differs from a registered issuer only in its path
* An `iss` that a workspace removed or replaced
* An `iss` that several workspaces registered, when no `aud_tenant` picks one
* An `aud_tenant` that names a workspace that hasn't registered the `iss`
* An assertion presented a second time
* An `aud` that isn't your authorization server's issuer
* A `resource` claim or parameter that isn't one of your servers, even when the other one is
* A Claude-issued assertion for an address your service hasn't verified, on a domain the workspace hasn't verified

For express admin setup, check that an administrator gets a passing connection test with each kind of issuer, and that every redirect back to Claude carries `iss` as your metadata advertises. Check that a run with a different issuer replaces the current ones. Then check that your server refuses:

* The scope, when the approver isn't a workspace administrator
* The scope, for another client or a redirect URI that doesn't match in full
* The scope in an ordinary sign-in, and that sign-in's token at the setup endpoint
* An issuer registered to another customer's workspace
* An issuer that is neither a Claude issuer URL nor the workspace's own single sign-on issuer

## Launch checklist

Anthropic marks only Verified listings as supporting Enterprise Managed Auth, and [Connector verification](/docs/connectors/verification#list-your-own-connector) explains how a listing becomes Verified. Before you declare support, confirm that:

* Every [case to check before launch](#cases-to-check-before-launch) passes for each kind of assertion your server accepts
* Your admin settings let a customer's administrator set trusted issuers
* Your listing and your setup documentation are published

Then declare support in the [developer portal](https://claude.ai/directory/manage):

1. Open your listing, and click **Declare support** on the **Auto-connect** card
2. Select **My server accepts ID-JAG tokens (jwt-bearer grant)**, which checks your server's metadata
3. Under **Identity sources your server accepts**, select **IdP-managed**, **Claude-issued**, or both
4. If you selected **Claude-issued** and use tenant IDs (`aud_tenant`), set **Tenant ID field in Claude-issued setup** to **Required** or **Optional**
5. Enter your setup documentation's URL in **Setup guide for admins**, and save

Anthropic may review the declaration before marking your listing, and always does if your metadata doesn't list the ID-JAG grant profile.

## Related resources

* [Authentication for connectors](/docs/connectors/building/authentication): baseline OAuth requirements your server must already meet
* [Lazy authentication](/docs/connectors/building/lazy-authentication): ask users to sign in only when Claude reaches a tool that needs their account
* [Test your connector](/docs/connectors/building/testing): verify your connector works end to end in Claude
* [Troubleshoot your connector](/docs/connectors/building/troubleshooting): diagnose common authentication and connection issues