# Support file uploads and downloads
Source: https://claude.com/docs/connectors/building/files

Let a tool on your MCP server receive files from Claude and return files to it: requirements, host approval, uploads, downloads, limits, and testing.

File transfers let a tool on your MCP server receive a user's file from Claude (an upload) or return a file to Claude (a download). For example, when a user asks Claude to save a PDF to a folder in your product, your tool receives the PDF. When a user asks for an export from your product, your tool returns the export.

This page is for developers whose remote MCP server already works as a connector in Claude. File transfers use an experimental MCP extension, [File Uploads and Downloads](https://github.com/modelcontextprotocol/experimental-ext-file-uploads/blob/main/specification/draft/file-uploads.md) (`io.modelcontextprotocol/files`). Expect breaking changes to the extension.

> [!NOTE]
>
> These cases are covered on other pages:
>
> * **Saving a file from an MCP App's view to the user's device**: see [Download files from your MCP App](/docs/connectors/building/mcp-apps/download-files)
> * **Which Claude apps, plans, and organizations have file transfers**: see [Send files to connected apps and save files from them](https://support.claude.com/en/articles/18534325-send-files-to-connected-apps-and-save-files-from-them)
> * **Building your first MCP server**: see [Build your first MCP server for Claude](/docs/connectors/building/quickstart)

First, [check the requirements](#requirements-for-file-transfers) and [advertise the extension](#advertise-the-extension). Then build uploads, downloads, or both:

* **Uploads**: [receive a file in a tool](#receive-a-file-in-a-tool)
* **Downloads**: [return a file from a tool](#return-a-file-from-a-tool)

## Requirements for file transfers

Before you build, check that your connector, server, storage, and account meet these requirements:

* **Directory listing**: Claude transfers files for connectors that people add from the [Connectors Directory](/docs/connectors/directory). The address that they connect to must exactly match an address on your listing. Adding your server by URL doesn't link the connector to your listing. If a connector isn't linked, Claude sends it no files and removes any files from its tools' results. Your server receives no error.
* **Server URL**: your listing needs one URL that every user connects to, or a fixed set under [**Multiple URLs**](/docs/connectors/building/authentication#servers-with-per-customer-urls). If each customer enters their own URL, such as with a **URL pattern**, Claude doesn't transfer files.
* **MCP revision**: serve [MCP revision 2026-07-28](https://modelcontextprotocol.io/specification/2026-07-28) over Streamable HTTP, along with the revisions that you serve today
* **Library**: use a version that supports revision 2026-07-28. To receive uploads, it must also let a tool return an `input_required` result with your own `_meta`. See the tested versions under [SDK support for file transfers](#sdk-support-for-file-transfers). Version 1.32.2 of `@modelcontextprotocol/sdk`, the package that the [quickstart](/docs/connectors/building/quickstart) uses, supports neither uploads nor downloads.
* **Storage**: for uploads, your storage must accept a whole file in one `PUT` or `POST` request. For downloads, it must serve a file to a `GET` request, in byte ranges if it can.
* **Approved hosts**: Anthropic must approve the hosts that store your connector's files. Your connector needs at least one approved host, even if every file goes through your MCP server. [Request approval for your hosts](#request-approval-for-your-hosts) before you build on them. Claude can also get files from your MCP server's own host, and send files to it with [`include` credentials](#targets-with-include-credentials). Claude refuses a URL on any other host, on an IP address, or on another company's storage or CDN host that all its customers share.
* **Account for testing**: use a Claude account that has access to file transfers. If it doesn't have access, or you aren't sure, email `mcp-review@anthropic.com` with the account's email address and ask to turn on file transfers for testing. For a Team or Enterprise organization, include the **Organization ID** from [**Organization settings > Organization and access**](https://claude.ai/admin-settings/organization). Use made-up files in your tests, not real ones. On Team and Enterprise plans, an Owner must also go to [**Organization settings > Connectors**](https://claude.ai/admin-settings/connectors). Under **File transfers**, the Owner turns on the **File uploads to connectors** toggle, the **File downloads from connectors** toggle, or both. Some organizations can't use file transfers, such as those with HIPAA settings, zero data retention, customer-managed encryption keys, an IP allowlist, or a default workspace that keeps data outside the US.

### Request approval for your hosts

Before Claude transfers files for a listing, Anthropic approves the listing's hosts. If your connector isn't listed yet, [submit it](/docs/connectors/building/submission) first. Approved hosts work for everyone who uses your connector and has file transfers, so [show file tools only to your test accounts](#test-in-claude-code) until you're ready to launch.

Request approval in the developer portal, with an account that can [manage your listing](/docs/connectors/building/managing-your-listing#access-the-dashboard):

1. Go to [claude.ai/directory/manage](https://claude.ai/directory/manage), open your connector, and select the **Settings** tab
2. Under **File hosts**, click the **Add hosts** (**+**) button. If the section says that requests aren't available for your organization, email your listing's name and hosts to `directory@anthropic.com` instead.
3. Enter the full name of each host that Claude sends files to or gets files from, up to 50 across all regions. If files go through your MCP server, include its host. If your storage generates host names, enter a wildcard, such as `*.downloads.example.com`.
4. Click the **Submit for review** button

Each host shows as **In review** until a reviewer decides, and then as **Approved** or **Not approved**. If a host shows **Needs your reply** or **Not approved**, click the status to answer the reviewer or see the reason. After approval, allow five minutes before you use a new host. To remove a host, click the trash can button on its row. A reviewer approves removals too.

Anthropic approves a host when it can confirm that you control it:

* **Your MCP server's domain**: the request is enough
* **Another domain of yours**: your own website or documentation shows that the domain is yours
* **Wildcard**, such as `*.downloads.example.com`: the domain is yours, and you control every name under it. Add `downloads.example.com` separately if you use it.
* **Bucket or account host on a storage provider's domain**: enter the exact host name. A reviewer can ask you to confirm that it's yours. If the portal refuses the host, serve the files from a host on your own domain.

An approval covers the server URLs that your listing had when it was approved. If you add or change a server URL, your hosts show as **Paused** and Claude stops transferring files. Under **File hosts**, click the **Request a review** button to have them approved for the new URL.

### URLs, headers, and fields of a target

A target is an object in your server's response that says where Claude sends or gets one file. In each upload target and download target, follow these rules:

* **Address**: use `https` on port 443 and a host name that resolves to public IPv4 addresses, with a certificate from a public certificate authority. Use TLS 1.3, or TLS 1.2 with an ECDHE suite that uses AES-GCM or ChaCha20-Poly1305. Use a host on a domain that you own where you can.
* **Authorization**: make the URL carry its own authorization, such as a short-lived signature, and set the target's `credentials` field to `"omit"`. If you sign the URL with temporary credentials, such as a cloud role's, use ones that last at least as long as the URL. Anyone who has the URL can use it until it expires, so make each URL work for one file, and either for its upload or for its download. For a URL on your MCP server itself, see [targets with `include` credentials](#targets-with-include-credentials).
* **Characters**: percent-encode spaces and other characters that a URL's query can't contain, and leave out `#`
* **Headers**: in the target's `headers` field, list only the headers that your storage needs, each name once. Headers that Claude refuses include `Authorization`, `Cookie`, `Host`, `Content-Length`, `Date`, and `User-Agent`.
* **Fields**: add no fields that the extension doesn't define
* **Logs**: keep target URLs, target headers, form fields, inline file data, and an upload's [`requestState`](#return-an-upload-target) out of logs, traces, and error reports

If a target's host, query, header, or field breaks a rule, expect these results:

* **Upload**: Claude refuses your server's whole response, including the targets for other files
* **Download**: Claude leaves that target's file out of the result, or replaces the result with an error

Have your storage answer at the target's URL directly. A redirect fails the transfer. Don't put a sign-in page, a bot challenge, or a filter on `User-Agent` or source address in front of the URL.

### Targets with `include` credentials

If a target's URL has the same scheme, host, and port as your connector's address, you can set `credentials` to `"include"`. Claude then sends or gets the file with the `Authorization` header that it sent on the tool call. For an `include` target, follow these rules:

* **Application**: name a URL that your MCP server's own application serves. Don't name one that another application on the same host serves, because that application would receive the user's token.
* **User**: check that the token belongs to the user that you issued the target to
* **Token lifetime**: a large upload can reach your server 20 minutes after the tool call, with that call's token. If your server can refuse the token by then, use `"omit"` for large files.
* **Several uploads**: use `"omit"` if you return several upload targets. With `"include"`, Claude has to start each upload within five minutes of your response, and it can send the files one after another.
* **Large downloads**: use `"omit"` for a large file. With `"include"`, Claude gets the whole file in one `GET` and doesn't resume it.
* **Refusal**: use `"omit"` if Claude calls your server without an `Authorization` header, or if your listing says that the connector handles personal health data. Claude refuses `include` targets in these cases, and for some other connectors.

## Advertise the extension

In your response to `server/discover`, list `io.modelcontextprotocol/files` under `capabilities.extensions`. If you take uploads, set it to `{ "upload": {} }`. If you only return files, set it to `{}`. `download` is a client setting, so leave it out. This example leaves out the response's other members:

```json theme={null}
{
  "supportedVersions": ["2026-07-28"],
  "capabilities": {
    "extensions": {
      "io.modelcontextprotocol/files": { "upload": {} }
    }
  }
}
```

Answer `server/discover` well within two seconds, in the same way on every instance of your server. Give every account the same response, unless you turn on revision 2026-07-28 account by account. In that case, respond to the accounts that don't have it with [error `-32022`](https://modelcontextprotocol.io/specification/2026-07-28/basic/versioning), as a JSON body with HTTP status `400`. In `data.supported`, list the revisions that they can use.

Neither that error nor a `401` for a missing or expired token stops file transfers for other accounts. If any instance responds with another error, such as `-32601`, Claude can stop using the extension with your server, even for other accounts, for about a day after the last error.

### Check what each call declares

In `params._meta`, each `tools/call` request of revision 2026-07-28 can declare that the client supports `upload`, `download`, both, or neither. Treat a request of an older revision as declaring neither. Read the declaration on every call. If the declaration has a `revision` field with a value that you don't know, treat the extension as not declared. This `_meta` value declares both:

```json theme={null}
{
  "io.modelcontextprotocol/clientCapabilities": {
    "extensions": {
      "io.modelcontextprotocol/files": { "upload": {}, "download": {} }
    }
  }
}
```

If a call doesn't declare what a tool needs, respond in this way:

* **You advertise `upload`, the call doesn't declare it, and a [file argument](#mark-the-file-argument) has a `size` above 0 and no `data`**: return error `-32021` and don't run the tool. `data` is the extension's field for a file's bytes in the call itself. Claude doesn't send it in a call that declares `upload`.
* **The call doesn't declare `download`**: respond without a download target. In `content`, say that no file was delivered and, if you can, where the user can get it. If the tool can't work without the download, return error `-32021` and don't run the tool.

Name what is missing in the error's `data.requiredCapabilities`. On a call of revision 2026-07-28, send the error as a JSON body with HTTP status `400`. This error leaves out `jsonrpc` and `id`:

```json theme={null}
{
  "error": {
    "code": -32021,
    "message": "This app can't send files to this connector, so the tool didn't run.",
    "data": {
      "requiredCapabilities": {
        "extensions": { "io.modelcontextprotocol/files": { "upload": {} } }
      }
    }
  }
}
```

## Receive a file in a tool

In an upload, Claude calls your tool twice, and the bytes go to your storage between the two calls:

1. Claude calls the tool with the file's name, type, size, and digest
2. Your server responds with an upload target for the file
3. Anthropic's servers send the bytes to the target
4. Claude calls the tool again with the same arguments, and your server runs the tool

The JSON examples of uploads leave out `jsonrpc`, `id`, and the request's `_meta`.

### Mark the file argument

A file argument is a tool argument that takes a user's file. To mark a file argument, add `x-mcp-file` to the object schema of a top-level argument. This tool takes a folder ID and a PDF:

```json theme={null}
{
  "name": "save_to_folder",
  "description": "Save a file to a folder",
  "annotations": { "title": "Save to folder", "readOnlyHint": false, "destructiveHint": true },
  "inputSchema": {
    "type": "object",
    "properties": {
      "folderId": { "type": "string" },
      "file": {
        "type": "object",
        "description": "A PDF of up to 50 MiB.",
        "x-mcp-file": { "accept": ["application/pdf"], "maxSize": 52428800 },
        "properties": {
          "id": { "type": "string", "minLength": 1, "maxLength": 128 },
          "name": { "type": "string" },
          "mimeType": { "type": "string" },
          "size": { "type": "integer", "minimum": 0 },
          "digest": {
            "type": "object",
            "properties": {
              "algorithm": { "const": "sha-256" },
              "value": { "type": "string" }
            },
            "required": ["algorithm", "value"]
          }
        },
        "required": ["id", "mimeType", "size"]
      }
    },
    "required": ["folderId", "file"]
  }
}
```

Copy the file object's `properties` and `required`. If you change them, Claude might not recognize the argument, and then calls that set it don't reach your server, or don't declare `upload`. These variations work, with `x-mcp-file` on the file object itself:

* **Optional file**: an `anyOf` of the file object and `{"type": "null"}`
* **Several files**: an array whose `items` is the file object
* **Digest that you verify**: `digest` added to the file object's `required`

Keep `x-mcp-file`, `allOf`, `anyOf`, and `oneOf` off the root of `inputSchema`. If the root has any of them, calls of the tool might not reach your server. Other root keywords, such as `patternProperties`, can stop file transfers.

Design the tool with these rules in mind:

* **Size and type**: state your limits in `description` as well, and check the size and type yourself. Claude can refuse a file over `maxSize` before it calls your tool, and `accept` is a hint.
* **Unknown types**: Claude takes `mimeType` from the file's name or its first bytes, and sends `application/octet-stream` for types that it doesn't know. Accept that value on the first call, and `text/plain` too if you take text files, such as JSON. Check the bytes on the second call.
* **Unverified fields**: don't assume that a field of the file argument is correct. Rely on `digest`, the SHA-256 of the bytes in base64url with no padding, only after you verify it.
* **New tool**: add the file argument to a new tool. A client without the extension can't reliably fill a file argument, so adding one to a tool that people use today can break that tool.
* **Tool list**: include the tool in every `tools/list` response to an account that you show it to, even if the request doesn't declare the extension. Then [check what each call declares](#check-what-each-call-declares).
* **Annotations**: in `annotations`, give a tool that saves a file a `title`, `readOnlyHint: false`, and `destructiveHint: true`. See [Provide tool annotations](/docs/connectors/building/review-criteria#provide-tool-annotations).
* **Validation**: check each call's arguments in your own code, with a validator that accepts `x-mcp-file`
* **Questions to the user**: don't return an input request from a tool that moves a file

### Return an upload target

On the first call of an upload, Claude sends the file's details and no bytes:

```json theme={null}
{
  "name": "save_to_folder",
  "arguments": {
    "folderId": "fld_8c1a",
    "file": {
      "id": "file-1",
      "name": "Q3 report.pdf",
      "mimeType": "application/pdf",
      "size": 41204133,
      "digest": {
        "algorithm": "sha-256",
        "value": "uU0nuZNNPgilLlLX2n2r-sSE7-N6U4D6ZVe-_rYh2sU"
      }
    }
  }
}
```

Check that the user can write to the destination, and check the quota, the type, and the size. If you can take the file, don't run the tool yet. Respond with an upload request, which asks Claude to send the file. An upload request is a result whose `resultType` is `input_required`, with `requestState` and with upload targets under `io.modelcontextprotocol/files` in its `_meta`. List one target for each file that has a `size` above 0 and no `data`:

```json theme={null}
{
  "result": {
    "resultType": "input_required",
    "requestState": "...",
    "_meta": {
      "io.modelcontextprotocol/files": {
        "uploads": [
          {
            "fileId": "file-1",
            "url": "https://upload.example.com/u/01JD3V7K2M?sig=...",
            "headers": { "Content-Type": "application/pdf" },
            "credentials": "omit"
          }
        ]
      }
    }
  }
}
```

Return the upload request as your response to Claude's first `tools/call`, and follow these rules:

* **Refusal**: if you can't take the file, return a result with `resultType` `"complete"`, `isError: true`, and a sentence in `content` that the user can act on. Refuse a call in which two files have the same `id`, or a file has `data` that you don't accept.
* **Input requests**: leave `inputRequests` out. Claude refuses an upload request that also asks for other input.
* **Target**: set `fileId` to the file's `id`. Claude sends a `PUT` unless you set `method` to `"POST"`. If your MCP server takes the upload itself, list `Content-Type: application/octet-stream`, so that its JSON parser leaves the body alone.
* **Form uploads**: if your storage takes nothing but `multipart/form-data`, use a target with the extension's [`form` field](https://github.com/modelcontextprotocol/experimental-ext-file-uploads/blob/main/specification/draft/file-uploads.md#upload-request). Set `method` to `"POST"` and list no `Content-Type` header. The form's fields can carry the authorization and the staging place instead of the URL.
* **Lifetime**: keep the URL valid for at least 20 minutes after you return it, or 75 minutes if you return several targets. A large file can reach your storage that late.
* **Staging**: point each URL at its own randomly named place in a staging location, which takes one write and enforces the declared size. Show no staged file to users until the second call succeeds.
* **Signed headers**: if the URL's signature can cover headers, have it cover `Content-Length` and a write-once condition as headers, not in the query. Use a condition that your storage enforces, such as `If-None-Match: *`. List it in the target's `headers`, and leave `Content-Length` out. Without `form`, Claude sets `Content-Length` to the file's `size`.
* **Signed headers with `boto3`**: create the client with the bucket's region and `Config(signature_version="s3v4", s3={"addressing_style": "virtual"})`. In some regions, the default signature covers neither header. Use a bucket with no dot in its name. A dot puts the URL on a host that all customers share.
* **Checksum of an empty body**: if your signed URL's query holds `x-amz-checksum-crc32=AAAAAA%3D%3D`, it names the checksum of an empty body. Create your storage's JavaScript client with `requestChecksumCalculation: "WHEN_REQUIRED"`.
* **Empty files**: return no target for a file whose `size` is 0. If your schema requires `digest` and the digest doesn't match, return a result with `isError: true`. If no file needs a target, run the tool and return its result.
* **Repeated calls**: the first call can arrive more than once. Respond with a new target and a new `requestState` each time.

Before the extension adopted `input_required`, an upload request had the `resultType` `upload_required`, with `uploads` directly in the result. Claude accepts both forms.

#### Build the `requestState` value

With `requestState`, your server matches the second call to the upload request that it issued. Your server creates this string, and Claude sends it back unchanged. Build it with these properties:

* **Contents**: tie it to the tool name, the arguments, each target, and the signed-in user's ID, and record that you issued an upload request. Leave out the access token, which can change between the two calls.
* **Protection**: keep the contents in storage that all your instances share, and use a random ID that looks them up as `requestState`. If you put the contents in the string itself, seal them with authenticated encryption and a key that all your instances hold.
* **Expiry**: make it expire after about an hour, or about two hours if you return several targets. Each target has to stop working before `requestState` expires.

### Accept the bytes of an upload

After your server returns an upload request, Anthropic's servers send each file to its target at most once. Unless the target has a `form` field, the body of the request is the file, with a `Content-Type` if you listed one. With `form`, the request is `multipart/form-data`. Each request has a `Content-Length` and the headers that you listed.

* **Success**: respond with a `2xx` status only after the whole file is stored. Claude ignores the response body. Send the response uncompressed.
* **Time**: receive the file within the [limits on file transfers](#limits-on-file-transfers)
* **Failure**: any other status fails the upload. If an upload fails, your server receives no second call, so delete staged bytes after `requestState` expires.

### Finish the upload on the second call

The second call of an upload has the same arguments as the first and adds `requestState` to `params`. The call doesn't prove that the bytes arrived. Complete these steps in order:

1. **State**: verify that you issued `requestState`, and that it hasn't expired or been used. If a check fails, return JSON-RPC error `-32602`.
2. **Call**: compare the tool name, the arguments, and the user with what `requestState` holds. Compare the arguments as JSON values, so that member order and number spelling don't matter. If they differ, return `-32602`.
3. **Files**: if the target can still overwrite the staged file, copy the file to a place in staging that is new for each call and that the target can't write. Use the copy from here on. Confirm with your storage that each file that you gave a target arrived, and check its size. Check its bytes if the tool restricts the type, and verify its digest if your schema requires one. If a check fails, return a result with `isError: true` and don't run the tool.
4. **Repeats**: if it's unsafe to run the tool twice, mark `requestState` as used in one atomic write to storage that all your instances share. If the string holds sealed contents, mark a random ID that you sealed in them, because another string can decode to the same contents. Keep the mark until `requestState` expires. If another call used it first, return `-32602`.
5. **Result**: finalize the file that you checked, copying it out of staging. Run the tool, and return its result. If you can't finalize the file, return a result with `isError: true` and don't run the tool. Keep the staged bytes until `requestState` expires.

Follow these rules as you check the files and return the result:

* **Digest**: hash the bytes yourself, or compare a SHA-256 that your storage computed. A value from the client or a weaker hash doesn't verify the file.
* **No second upload request**: don't answer the second call with another upload request
* **Secrets**: keep the upload URL and `requestState` out of results and errors
* **Time**: respond well within 60 seconds. If Claude doesn't receive your response in 60 seconds, it can tell the user that it doesn't know whether the tool ran.

### SDK support for file transfers

To receive uploads, use the low-level `Server` in the TypeScript or Python SDK. The samples were run with these versions:

* **TypeScript**: `@modelcontextprotocol/server` 2.4.0, served with `createMcpHandler`
* **Python**: `mcp` 2.3.0. Return results as dictionaries that include `resultType`, and in `tools/list` results also `ttlMs` and `cacheScope`. Put a valid `content` list in each `complete` result. Without one, the SDK can drop `isError`, and a refusal looks like a success.

In Python, `MCPServer` in `mcp` 2.3.0 and `FastMCP` in `fastmcp` 4.0.10 turn an upload request that a tool returns as a dictionary into an ordinary result, so Claude sends no file.

The samples advertise the extension, require sign-in, read what a call declares, and answer the first call of an upload. They leave out your other tools, empty files, and your checks of the user's permissions, the quota, the type, and the size. Define these names yourself, above the sample:

* **Tools**: `listTools`, `createTarget`, and `secondCall` (in Python, `list_tools`, `create_target`, and `second_call`). `createTarget` returns a signed URL and `requestState`.
* **Sign-in in TypeScript**: `signIn` is Express middleware. It responds with a `401` that names [your discovery metadata](/docs/connectors/building/authentication#serve-discovery-metadata) to a request whose token is missing, invalid, expired, or issued for another server. For a valid token, it sets `req.auth`, which your code reads as `ctx.http?.authInfo`.
* **Sign-in in Python**: `AUTH` is an `AuthSettings` from the SDK, with your authorization server's URL as `issuer_url` and your connector's address as `resource_server_url`. Keep `AUTH` and `TOKEN_VERIFIER` in the sample. Without them, a call with no token reaches your tool.
* **Token check in Python**: `TOKEN_VERIFIER` is an object with an async `verify_token` method. It returns `None` for a token that is invalid, expired, or issued for another server, and an `AccessToken` for a valid one. Your code reads that with `get_access_token()` from `mcp.server.auth.middleware.auth_context`.

> [tab] TypeScript
>
> ```ts theme={null}
> import { createMcpHandler, ProtocolError, Server } from "@modelcontextprotocol/server";
> import { hostHeaderValidation, originValidation } from "@modelcontextprotocol/express";
> import { toNodeHandler } from "@modelcontextprotocol/node";
> import express from "express";
>
> const FILES = "io.modelcontextprotocol/files";
> const HOSTS = ["mcp.example.com"];
>
> function checkUpload(params: any, declared: any) {
>   const { file } = params.arguments;
>   const canUpload = declared.upload instanceof Object && !Array.isArray(declared.upload);
>   if (!canUpload && file.size > 0 && file.data === undefined) {
>     throw new ProtocolError(-32021, "This app can't send files to this connector, so the tool didn't run.", {
>       requiredCapabilities: { extensions: { [FILES]: { upload: {} } } }
>     });
>   }
> }
>
> async function firstCall(params: any, ctx: any): Promise<any> {
>   const { file } = params.arguments;
>   if (file.data !== undefined) {
>     return {
>       resultType: "complete",
>       isError: true,
>       content: [{ type: "text", text: "This tool doesn't take a file's data in the call." }]
>     };
>   }
>   const { url, requestState } = await createTarget(params, ctx);
>   return {
>     resultType: "input_required",
>     requestState,
>     _meta: {
>       [FILES]: {
>         uploads: [{ fileId: file.id, url, headers: { "Content-Type": file.mimeType }, credentials: "omit" }]
>       }
>     }
>   };
> }
>
> function makeServer() {
>   const server = new Server(
>     { name: "example", version: "1.0.0" },
>     { capabilities: { tools: {}, extensions: { [FILES]: { upload: {} } } } }
>   );
>   server.setRequestHandler("tools/list", listTools);
>   server.setRequestHandler("tools/call", async (request, ctx) => {
>     const envelope = (ctx.mcpReq.envelope ?? {}) as Record<string, any>;
>     // Treat a call of an older revision as declaring neither direction.
>     const isNew = envelope["io.modelcontextprotocol/protocolVersion"] >= "2026-07-28";
>     const settings = envelope["io.modelcontextprotocol/clientCapabilities"]?.extensions?.[FILES] ?? {};
>     // This server knows no "revision".
>     const declared = !isNew || "revision" in settings ? {} : settings;
>     try {
>       checkUpload(request.params, declared);
>       const state = ctx.mcpReq.requestState();
>       return state === undefined
>         ? await firstCall(request.params, ctx)
>         : await secondCall(request.params, declared, ctx, state);
>     } catch (error) {
>       if (error instanceof ProtocolError) throw error;
>       // Log the error's type, not its text, which can hold a URL.
>       return {
>         resultType: "complete",
>         isError: true,
>         content: [{ type: "text", text: "The tool failed. It might have done part of its work." }]
>       };
>     }
>   });
>   return server;
> }
>
> const app = express();
> app.use(hostHeaderValidation(HOSTS), originValidation(HOSTS));
> app.use("/mcp", signIn);
> const handler = toNodeHandler(createMcpHandler(makeServer, { responseMode: "json" }));
> app.all("/mcp", (req, res) => handler(req, res, req.body));
> app.listen(3000);
> ```

> [tab] Python
>
> ```python theme={null}
> from mcp.server.lowlevel import Server
> from mcp.server.transport_security import TransportSecuritySettings
> from mcp.shared.exceptions import MCPError
>
> FILES = "io.modelcontextprotocol/files"
>
> def check_upload(params, declared):
>     file = params.arguments.get("file", {})
>     # The value of "upload" is {}, which is false in Python, so test its type.
>     can_upload = isinstance(declared.get("upload"), dict)
>     if not can_upload and file["size"] > 0 and "data" not in file:
>         raise MCPError(
>             -32021,
>             "This app can't send files to this connector, so the tool didn't run.",
>             {"requiredCapabilities": {"extensions": {FILES: {"upload": {}}}}},
>         )
>
> async def first_call(params, ctx):
>     file = params.arguments["file"]
>     if "data" in file:
>         return {
>             "resultType": "complete",
>             "isError": True,
>             "content": [{"type": "text", "text": "This tool doesn't take a file's data in the call."}],
>         }
>     url, request_state = await create_target(params, ctx)
>     target = {
>         "fileId": file["id"],
>         "url": url,
>         "headers": {"Content-Type": file["mimeType"]},
>         "credentials": "omit",
>     }
>     return {
>         "resultType": "input_required",
>         "requestState": request_state,
>         "_meta": {FILES: {"uploads": [target]}},
>     }
>
> async def call_tool(ctx, params):
>     # Treat a call of an older revision as declaring neither direction.
>     meta = (ctx.protocol_version >= "2026-07-28" and ctx.meta) or {}
>     caps = meta.get("io.modelcontextprotocol/clientCapabilities") or {}
>     settings = (caps.get("extensions") or {}).get(FILES) or {}
>     # This server knows no "revision".
>     declared = {} if "revision" in settings else settings
>     try:
>         check_upload(params, declared)
>         if params.request_state is None:
>             return await first_call(params, ctx)
>         return await second_call(params, declared, ctx, params.request_state)
>     except MCPError:
>         raise
>     except Exception:
>         # Log the error's type, not its text, which can hold a URL.
>         return {
>             "resultType": "complete",
>             "isError": True,
>             "content": [{"type": "text", "text": "The tool failed. It might have done part of its work."}],
>         }
>
> server = Server("example", on_list_tools=list_tools, on_call_tool=call_tool)
> server.extensions[FILES] = {"upload": {}}
> app = server.streamable_http_app(
>     json_response=True,
>     transport_security=TransportSecuritySettings(allowed_hosts=["mcp.example.com"]),
>     auth=AUTH,
>     token_verifier=TOKEN_VERIFIER,
> )
> ```

In `firstCall` and `secondCall`, throw the errors that you mean to send, such as `-32602`. The samples turn every other exception there into a result with `isError: true`. In `listTools`, catch exceptions yourself and throw error `-32603` with your own message (in Python, with `from None`). Otherwise, an exception's text can reach Claude or your logs, with any URL in it.

In TypeScript, don't run a body parser on `/mcp` unless your server needs one for [lazy authentication](/docs/connectors/building/lazy-authentication#answer-a-protected-call-with-401-before-the-mcp-sdk-runs), and don't use `createMcpExpressApp()`, which adds `express.json()`. By default, that parser refuses a call over 100 KiB. Express can also log a call that the parser can't read, including its `requestState`. For lazy authentication, use `express.json({ limit: "4mb" })` and an Express error handler that doesn't log the request.

To confirm that your library sends the upload request's `resultType`, `requestState`, and targets, [test your server with curl](#test-your-server-with-curl).

## Return a file from a tool

In a download, your tool's result says where the file is, and Anthropic's servers get it from there. The JSON example leaves out `jsonrpc` and `id`.

### List the file in the result

Add a download target for each file to the result's `_meta`, and describe the file in `content`. If the result has `structuredContent`, describe the file in that field too. This result returns one CSV file:

```json theme={null}
{
  "result": {
    "resultType": "complete",
    "content": [{ "type": "text", "text": "Offering q3-orders.csv for download." }],
    "_meta": {
      "io.modelcontextprotocol/files": {
        "downloads": [
          {
            "name": "q3-orders.csv",
            "mimeType": "text/csv",
            "size": 20971520,
            "digest": {
              "algorithm": "sha-256",
              "value": "Oc8Nw8lkNGMsrnY87ttPsxM_LQMU2sEeeLbd6zmwGmI"
            },
            "url": "https://download.example.com/d/01JD3V9P4Q?sig=...",
            "credentials": "omit"
          }
        ]
      }
    }
  }
}
```

Write each target with these rules in mind:

* **URL**: give the address that responds with the file itself. If your API redirects to storage, have your server request the file without following the redirect. Give the storage address that the `Location` header names, which has to be on an approved host. Following the redirect can use up a single-use URL.
* **Permission**: before you create the URL, check that the user can read the file
* **Size and type**: state the exact `size` and the real `mimeType`
* **Digest**: state the SHA-256 of the whole file if you have it, in base64url with no padding. The download fails if the bytes don't match `size` or `digest`.
* **Name**: give a file name with an extension and no folders. Claude can shorten or change the name.
* **Ready files**: list a file only after it's ready to fetch, and don't change the file while its URL is valid
* **Lifetime**: keep the URL valid for about an hour, and let it serve more than one `GET` if your storage can
* **No copies**: don't repeat the URL, its query string or a long value from it, a token from its path, or a header's value elsewhere in the result, and add no other signed link to your storage. A copy can cause Claude to leave the file out or replace the result with an error.
* **When to return a file**: return a target from a tool that is meant to hand over a file, such as an export, in a result without `isError: true`. Make the tool safe to repeat.

### Serve the download

Claude can fetch a file whole. With `"omit"`, it can also fetch the file in parts, or from where an earlier request stopped. Set up your storage to answer these requests:

* **`GET` for a whole file**: respond with status `200` and the whole file
* **`GET` with a `Range` header**: respond with status `206`, the bytes that the header asks for, and a `Content-Range` header. If your storage can't serve parts, respond with `200` and the whole file. A file too large for one request then can't be fetched.
* **`ETag`**: send the same strong `ETag` in each response if you can. Without it, Claude might not finish a large download.
* **Encoding**: send the file uncompressed

A redirect or any other status fails the download.

## Limits on file transfers

Keep each transfer within these limits:

| What is limited | Limit | If you exceed the limit |
| - | - | - |
| Files in one call of an upload | 10. Claude Code sends up to 8. | A call with more files doesn't reach your server |
| Files in one download result | 10 | Claude leaves out the rest |
| Time to respond to each call, including both calls of an upload | 60 seconds | Claude can tell the user that it doesn't know whether the tool ran |
| Time for both calls of an upload and all their files, in a Claude chat | About 200 seconds | The upload fails, or Claude can tell the user that it doesn't know whether the tool ran |
| Response that finishes an upload, asks Claude to send a file, or returns a file | Under 1,000,000 bytes, with room to spare. The bytes at a target don't count. | Claude can refuse the response |
| Time to receive an upload and respond | The longer of 80 seconds, or 30 seconds plus 1 second for each 4 MiB | The upload fails |
| Time to respond after an upload's last byte | 60 seconds, which also count toward the time to receive the upload | The upload fails |
| Pause in reading an upload | 30 seconds | The upload fails |
| Time to start responding to a `GET` | 30 seconds | The download fails |
| Time to send the body of a `GET` response | 30 seconds plus 1 second for each 256 KiB, with at least 1.875 MiB in any 30 seconds | The download fails |
| Total time of one `GET` | 290 seconds | The download fails |
| Target URL | 8,192 bytes | Claude refuses the upload request, or leaves the file out of a download |
| Target headers | 16 headers, with names up to 128 bytes and values up to 4,096 bytes | The same results as for the URL |
| Form of an upload target | 32 fields. Names up to 128 bytes, values up to 8,192 bytes, and 65,536 bytes in all. | Claude refuses the upload request |
| `requestState` | Keep it under 32,000 ASCII characters | Claude can refuse the upload request |

Send each result with HTTP status `200`. Under another status, Claude might read it as an error, or not at all.

## Test file transfers

Test your server on its own first, and then test it in Claude Code.

### Test your server with curl

In your terminal, send the first call of an upload to your own address, with your own token, tool, and arguments. The tool's name is in the `Mcp-Name` header and in `params`. Set `size` to the size of a file that you have, and add `digest` if your schema requires it:

```bash theme={null}
curl --include 'https://mcp.example.com/mcp' \
  --header 'Authorization: Bearer TOKEN' \
  --header 'Content-Type: application/json' \
  --header 'Accept: application/json, text/event-stream' \
  --header 'MCP-Protocol-Version: 2026-07-28' \
  --header 'Mcp-Method: tools/call' \
  --header 'Mcp-Name: save_to_folder' \
  --data '{"jsonrpc": "2.0", "id": 1, "method": "tools/call", "params": {
    "name": "save_to_folder",
    "arguments": {"folderId": "fld_8c1a", "file": {
      "id": "file-1", "name": "Q3 report.pdf",
      "mimeType": "application/pdf", "size": 41204133}},
    "_meta": {
      "io.modelcontextprotocol/protocolVersion": "2026-07-28",
      "io.modelcontextprotocol/clientInfo": {"name": "test", "version": "1"},
      "io.modelcontextprotocol/clientCapabilities": {"extensions": {
        "io.modelcontextprotocol/files": {"upload": {}, "download": {}}}}}}}'
```

Your server responds with an [upload request](#return-an-upload-target). Next, test the rest of the upload:

1. From a machine outside your network, send the file to the target's URL. Replace `FILE` and `URL`, and use your target's method and headers:

   ```bash theme={null}
   curl --http1.1 --ipv4 --request PUT --data-binary @FILE \
     --header 'Content-Type: application/pdf' --header 'Expect:' --max-time 80 \
     --output /dev/null --write-out '%{http_code}\n' 'URL'
   ```

   The command prints your storage's status, such as `200`. If the target lists no `Content-Type`, write `--header 'Content-Type:'`, so that curl doesn't add its own. For a file over 200 MiB, raise `--max-time` to 30 plus one second for each 4 MiB.
2. Send the first call again, with `"id": 1` changed to `"id": 2`. Add `"requestState": "..."` beside `"name"`, with the value that your server returned. The tool runs, and your server responds with its result.
3. Check that your server refuses these calls without running the tool. Start each check with a new first call:
   * **Changed argument, another user, or a letter of `requestState` changed in the middle or 10 places from either end**: your server responds with `-32602`
   * **No token, or a made-up token**: your server responds with `401`
   * **No upload, or bytes of another size**: your server responds with `isError: true`
   * **No `upload` in the first call's declaration**: your server responds with `-32021`
   * **A repeat of a second call that succeeded**: if it's unsafe to run the tool twice, your server responds with `-32602`
   * **Two copies of a second call, sent at once**: if it's unsafe to run the tool twice, your server runs it once, and responds to the other copy with `-32602` or `isError: true`

For a download, call your tool in the same way, for a file of at least 300 bytes that doesn't repeat. Then fetch its target's URL with `curl`, once whole and once with `--range 100-199`. If the URL is single-use, get a new one for the second fetch. If your storage serves parts, it responds with `200`, and then with `206` and the file's bytes 100 to 199.

### Test in Claude Code

To test with Claude, you need a published directory listing with [approved hosts](#request-approval-for-your-hosts). To get a listing, [submit your connector](/docs/connectors/building/submission). Use the connector as added from that listing, and an [account that has file transfers](#requirements-for-file-transfers).

By default, everyone who uses your connector can see a new tool once you deploy it. To test the tool before other people see it, include it in `tools/list` responses only for your test accounts. Set `cacheScope` to `"private"` in all your `tools/list` responses.

Claude can keep an account's `tools/list` response for up to about six hours, so add each test account before it connects to your connector. If an account connected first, the new tool can take that long to appear.

1. In [your connectors](https://claude.ai/customize/connectors/yours), remove the connector if you added it by URL, and [add it from the directory](/docs/connectors/directory)
2. Remove or disable every other entry for your server in Claude Code, such as one from a plugin or an administrator. Claude Code uses that entry in place of the connector. To find or turn off an entry, run `/mcp` at the Claude Code prompt. It lists a replaced connector as hidden. For an entry that you added, run `claude mcp remove` with its name in your terminal.
3. If Anthropic gave you a Claude Code version to test with, [install that version](https://code.claude.com/docs/en/setup#install-a-specific-version), [turn off auto-updates](https://code.claude.com/docs/en/setup#disable-auto-updates), and start it in your terminal. Otherwise, start the newest version from the [`latest` release channel](https://code.claude.com/docs/en/setup#configure-release-channel). Sign in with the Claude account that you added the connector to, with no API key set. Then quit, and start an interactive session in a new terminal, not in plan mode or Don't Ask mode.
4. At the Claude Code prompt, ask Claude to send a test file from the folder where you started it to your tool, or to get one from your tool
5. Approve the tool call and the transfer when Claude asks

After an upload, the file is in your product. After a download, your storage has served a `GET` for the file.

## Troubleshoot file transfers

Read the tool result in Claude Code first, because it can say why a transfer failed. Your server isn't told when Claude refuses its response. If the result gives no reason, check which requests reached your server and your storage, and find that symptom in this list:

* **No file moves, and Claude shows no error**: check the [requirements](#requirements-for-file-transfers) and each step of the [test in Claude Code](#test-in-claude-code). Then check for these causes:
  * Your server responded to `server/discover` with [an error that stops file transfers](#advertise-the-extension) in the last day. Wait a day, and start a new session.
  * `DISABLE_TELEMETRY`, `DO_NOT_TRACK`, or `CLAUDE_CODE_DISABLE_NONESSENTIAL_TRAFFIC` is set. Claude Code doesn't transfer files in that session, so unset all of them.
  * You run Claude Code in print mode (`claude -p`). Start an interactive session instead.
  * You're signed in to another organization. Run `/status` at the Claude Code prompt, and sign in with the account that you added the connector to.
* **Your server receives no call**: check the server's address against your listing, and the tool's schema against the [file argument](#mark-the-file-argument)
* **Your Python server responds with `500`, and its log says "Task group is not initialized"**: you mounted `app` in another app. Serve it as its own process.
* **Your server responds with `421`, or with `403` and `Invalid Host`**: list your host name in `allowed_hosts` (Python) or `hostHeaderValidation` (TypeScript)
* **Your server refuses a browser-based client with `403` and `Invalid Origin`**: list the client's origin in `allowed_origins` (Python) or its host name in `originValidation` (TypeScript)
* **The result includes "has not approved this connector's current address"**: you added or changed a server URL on your listing after Anthropic approved your hosts. [Request approval again](#request-approval-for-your-hosts).
* **Your server receives the first call, and your storage receives no upload**: check the URL's host against the [requirements](#requirements-for-file-transfers), an `include` target against [its rules](#targets-with-include-credentials), and your server's response against the [upload request](#return-an-upload-target)
* **Your storage receives an upload, and your server receives no second call**: check how your storage [responds to the upload](#accept-the-bytes-of-an-upload), such as with a redirect, too late, or before it had the whole file
* **Your server returns a download target, and your storage receives no `GET`**: check the URL's host against the [requirements](#requirements-for-file-transfers), and check that Claude Code isn't in plan mode. Compare the target with the [rules for targets](#urls-headers-and-fields-of-a-target), and an `include` target with [its rules](#targets-with-include-credentials).
* **An error replaces your tool's result**: look for a copy of the download URL outside its target, a header name listed twice, or a response over its [limit](#limits-on-file-transfers)
* **Your storage receives a `GET`, and the download fails**: compare the status, size, digest, and `ETag` that your storage sends with [what Claude expects](#serve-the-download)

## Next steps

* [File Uploads and Downloads extension](https://github.com/modelcontextprotocol/experimental-ext-file-uploads/blob/main/specification/draft/file-uploads.md): read the complete rules for servers
* [Connector pre-submission checklist](/docs/connectors/building/review-criteria): check your tools before you submit your connector
* [Troubleshoot your connector](/docs/connectors/building/troubleshooting): fix connection and sign-in failures