# Build an MCP server for Claude
Source: https://claude.com/docs/connectors/building/index

Build a remote MCP server that people use as a connector in Claude: where it runs, authentication, what it exposes, size and timeout limits, and distribution.

An MCP server gives Claude access to your product or data, and people who use Claude see it as a connector. It's the piece of your [plugin](/docs/build/overview) that reaches your product: the plugin's `.mcp.json` points at the server you build and host, and any skills you include teach Claude how to use it. Claude connects to your server from claude.ai, Claude Desktop, Claude mobile, Cowork, and Claude Code, and the same connector infrastructure backs all of them.

This page is for developers building a remote MCP server for other people to use in Claude. It covers the decisions you make as you build, in the order you meet them, and what Claude's MCP client supports for each one.

> [!NOTE]
>
> * If you're new to the protocol itself, see [Model Context Protocol (MCP)](/docs/connectors/building/mcp) for a short orientation
> * If you want to build a minimal server first and watch Claude call it, see [Build your first MCP server for Claude](/docs/connectors/building/quickstart)
> * If you're not sure your plugin needs an MCP server, see [Decide what to include in your plugin](/docs/connectors/building/what-to-build)

## Plan your server

Claude implements a subset of the MCP specification, with its own callback URL and its own size and timeout limits.

> [!TIP]
>
> To build with Claude's help, install the official [`mcp-server-dev` plugin](https://github.com/anthropics/claude-plugins-official/tree/main/plugins/mcp-server-dev) in Claude Code. It walks you through building, testing, and packaging an MCP server interactively, using these docs as its reference.

### Choose where the server runs

A remote server runs on infrastructure you host and is reachable over the internet. Claude connects to it from every Claude app, and a remote server is the recommended kind for a directory listing.

A local server runs on the user's computer. To package one for the Claude desktop app, see [Build a desktop extension with MCPB](/docs/connectors/building/mcpb).

A transport is how Claude and your server exchange MCP messages. Use [Streamable HTTP](https://modelcontextprotocol.io/specification/latest/basic/transports/streamable-http), which the MCP specification defines for remote servers. Claude also supports the legacy [HTTP+SSE transport](https://modelcontextprotocol.io/specification/2024-11-05/basic/transports#http-with-sse), which is being deprecated in favor of Streamable HTTP.

### Choose how users authenticate

Decide on authentication before you write tool code. Claude's OAuth client differs from the generic MCP specification in a few places.

Your server can let Claude in with OAuth 2.0, where each user signs in with their own account; with a static credential that Claude sends as a request header on every call; or with no authentication at all. [Supported authentication types](/docs/connectors/building/authentication#supported-authentication-types) lists each type and which ones you contact Anthropic to use.

If you use OAuth, check these parts of your setup against Claude's client:

* **Specification version**: Claude follows the [2025-03-26](https://modelcontextprotocol.io/specification/2025-03-26/basic/authorization), [2025-06-18](https://modelcontextprotocol.io/specification/2025-06-18/basic/authorization), and [2025-11-25](https://modelcontextprotocol.io/specification/2025-11-25/basic/authorization) authorization specifications
* **Client registration**: Claude can register itself with your authorization server through Dynamic Client Registration (DCR). If your server doesn't support DCR, [Register Claude as an OAuth client](/docs/connectors/building/authentication#register-claude-as-an-oauth-client) lists the other ways to give Claude a client identity
* **Redirect URI**: allow `https://claude.ai/api/mcp/auth_callback` for the hosted surfaces and a loopback redirect for Claude Code, as [Callback URLs](/docs/connectors/building/authentication#callback-urls) describes
* **Token refresh**: Claude refreshes access tokens when they expire. [Token refresh](/docs/connectors/building/authentication#token-refresh) has the requirements for your token endpoint

If you need one of these related flows, follow its page:

* **[Lazy authentication](/docs/connectors/building/lazy-authentication)**: if some of your tools work without the user's account, people can use those right away and sign in only when Claude reaches a tool that needs it
* **[Enterprise Managed Auth](/docs/connectors/building/enterprise-managed-auth)**: support auto-connect, so an organization can connect its users without a consent screen

### Decide what the server exposes

Your server can expose these to Claude:

* [Tools](https://modelcontextprotocol.io/specification/latest/server/tools), [prompts](https://modelcontextprotocol.io/specification/latest/server/prompts), and [resources](https://modelcontextprotocol.io/specification/latest/server/resources)
* [Text](https://modelcontextprotocol.io/specification/latest/schema#textcontent) and [image-based](https://modelcontextprotocol.io/specification/latest/server/tools#image-content) tool results
* [Text](https://modelcontextprotocol.io/specification/latest/schema#textresourcecontents) and [binary](https://modelcontextprotocol.io/specification/latest/schema#blobresourcecontents) resources

On specification version 2026-07-28, your server can also ask the person for input during a tool call, with a form or a link. See [Ask the user for input with MCP elicitation](/docs/connectors/building/elicitation) for where Claude shows these requests, the specification version to target, and the limits.

Claude doesn't yet support these MCP features, so don't build a feature that depends on them:

* Resource subscriptions
* Sampling
* Advanced or draft capabilities, apart from [Skills over MCP](/docs/connectors/building/skills) and [file transfers](/docs/connectors/building/files)

If you plan to list the server in the directory, [Design tools that pass review](/docs/connectors/building/review-criteria#design-tools-that-pass-review) covers how to name, describe, and annotate tools.

### Design within the size and timeout limits

Keep tool results and tool call durations within these limits. They differ between the hosted surfaces and Claude Code.

| Limit | claude.ai and Desktop | Claude Code |
| - | - | - |
| Maximum tool result size | \~150,000 characters | 25,000 tokens, configurable with `MAX_MCP_OUTPUT_TOKENS` |
| Tool call timeout | 240 seconds per tool call | Configurable with `MCP_TOOL_TIMEOUT` |

If a tool starts a job that can outlast the timeout, such as a report export, see [MCP tasks for server authors](https://code.claude.com/docs/en/mcp#mcp-tasks-for-server-authors) for how to accept the job and report its result later. [MCP tasks in cloud sessions and claude.ai chats](https://code.claude.com/docs/en/mcp#mcp-tasks-in-the-cloud) lists where a connector call can become a task.

Once your server advertises file transfers, also follow the [limits on file transfers](/docs/connectors/building/files#limits-on-file-transfers).

### Decide whether to support file uploads and downloads

File transfers let a tool receive a user's file from Claude or return a file to Claude, with the bytes outside the tool call and its result. To build them, see [Support file uploads and downloads](/docs/connectors/building/files).

### Decide whether to add interactive UI

An MCP App is interactive UI that your MCP server renders inside a Claude conversation, such as an interactive chart or map. It's optional, and you build it as part of the same server. [Get started with MCP Apps](/docs/connectors/building/mcp-apps/getting-started) shows an example and how to build your own.

## Test your server against Claude

You test against the real Claude client, not a staging environment. [Test your connector](/docs/connectors/building/testing) covers adding the server to Claude as a custom connector, validating auth flows with the MCP Inspector, tunneling a local server, and preparing a test account for Verified review. To connect and debug from the Claude Code command line, see the [Claude Code MCP quickstart](https://code.claude.com/docs/en/mcp-quickstart).

## Decide how people get your server

People add your server to Claude as a connector in one of these ways:

* **As a custom connector**: a user or an organization Owner adds it by entering its URL, with no review by Anthropic
* **From the directory**: you publish it in the directory after Anthropic approves it, so people find it in Claude. [Publish to the directory](/docs/directory/publish) covers who can submit and what review involves
* **Inside a plugin**: you bundle the server with the skills that teach Claude to use it, so people install both together. See [Plugin structure and testing](/docs/plugins/build)

Directory and custom connectors run on the same infrastructure. [Directory connectors vs custom connectors](/docs/connectors/building/directory-vs-custom) compares the two and explains when to offer both.

## Related resources

These resources cover the MCP protocol itself rather than Claude's client:

* **SDKs**: the [TypeScript](https://github.com/modelcontextprotocol/typescript-sdk) and [Python](https://github.com/modelcontextprotocol/python-sdk) SDKs contain server implementation examples
* **Protocol specification**: [modelcontextprotocol.io](https://modelcontextprotocol.io)
* **Authorization specification**: read the [authorization spec](https://modelcontextprotocol.io/specification/latest/basic/authorization), especially the third-party service flows
* **MCP Inspector**: validate auth flows outside Claude with the [inspector](https://modelcontextprotocol.io/docs/tools/inspector)

## Next steps

* [Authentication for connectors](/docs/connectors/building/authentication): pick an authentication type and meet Claude's OAuth requirements
* [Test your connector](/docs/connectors/building/testing): add your server as a custom connector and debug connection failures
* [Plugin structure and testing](/docs/plugins/build): bundle your connector with skills so people install both together
* [Publish to the directory](/docs/directory/publish): submit your connector for review so people find it in claude.ai on the web, the desktop and mobile apps, and Cowork. Anyone on a paid Claude plan can submit, and on Team and Enterprise an Owner submits