# Lazy authentication for MCP servers
Source: https://claude.com/docs/connectors/building/lazy-authentication

Let users call public tools immediately and defer OAuth until a protected tool is actually invoked.

A connector that uses OAuth sign-in normally asks each person to sign in as soon as they add it. With lazy authentication, sometimes called mixed auth, your MCP server lets Claude connect, list tools, and call the tools that don't need the person's account right away, and asks for sign-in only when Claude calls a tool that does. A product catalog can be browsed anonymously, for example, while an order history can't.

When Claude reaches a protected tool, it shows the sign-in prompt inline in the conversation, and after the person signs in it retries the same tool call. The challenge your server sends to trigger that prompt follows the [MCP authorization specification](https://modelcontextprotocol.io/specification/latest/basic/authorization).

This page is for developers whose MCP server has some tools that work without the user's identity. It walks through excerpts from an example Express server, a single `src/index.ts` file built on `@modelcontextprotocol/sdk` over Streamable HTTP, to show what your own server needs at each step. For the OAuth requirements every server must meet regardless of when it asks for sign-in, see [Authentication for connectors](/docs/connectors/building/authentication).

## See what the user experiences

A user of a lazy-auth connector goes through these steps:

1. They add your connector and start using it. Claude calls your public tools with no sign-in prompt.
2. They ask for something that needs their account. Claude calls the protected tool, your server refuses it, and an inline **Connect** card appears in the conversation.
3. They click **Connect** and sign in to your service in a popup.
4. Claude retries the same tool call automatically with the new token, and the turn continues with no context lost.

> [!NOTE]
>
> If the user's organization has [Enterprise Managed Auth](/docs/connectors/building/enterprise-managed-auth) configured for your connector, the same refusal triggers a silent token exchange instead of the **Connect** card. Claude retries the tool call automatically and the user sees no prompt.

## Build lazy authentication on your server

Your MCP server and your authorization server each have a part in making lazy authentication work.

### Decide which tools need the user's account

Split your tools into the ones anyone can call and the ones that act on the signed-in user's data. Claude can call the first group before sign-in, so keep it to tools that are safe without an identity, such as browsing a public catalog.

In the example server, `list_products` is public and `get_my_orders` is protected. The protected names go in a `PROTECTED_TOOLS` set that the [HTTP handler's gate](#answer-a-protected-call-with-401-before-the-mcp-sdk-runs) checks. List your own protected tools there.

### Answer a protected call with 401 before the MCP SDK runs

Claude starts sign-in only when the HTTP request itself fails with `401 Unauthorized` and a [`WWW-Authenticate`](https://datatracker.ietf.org/doc/html/rfc6750#section-3) header. A tool handler can't produce that response: once the MCP SDK is running a tool, whatever the handler returns is wrapped in a `200`. The check has to run in your HTTP handler, on the parsed JSON-RPC body, before the request reaches the SDK.

On your server, when a request is a `tools/call` for a protected tool and carries no valid bearer token:

* Respond with HTTP status `401`
* Set a `WWW-Authenticate: Bearer` header whose `resource_metadata` parameter points at your [protected resource metadata](#serve-the-discovery-documents) document
* Optionally add a `scope` parameter naming the minimum scopes your protected tools need
* Return from the handler before calling the MCP SDK, and keep the check before `transport.handleRequest` even if your server uses stateful Streamable HTTP sessions

The response Claude expects looks like this:

```http theme={null}
HTTP/1.1 401 Unauthorized
WWW-Authenticate: Bearer error="invalid_token", error_description="Authentication required for this tool", resource_metadata="https://example.com/.well-known/oauth-protected-resource/mcp", scope="orders:read"

{"error":"invalid_token","error_description":"Authentication required for this tool"}
```

The `401` status and the `WWW-Authenticate` header carry the signal, and the body is advisory. The `scope` parameter tells Claude which scopes to request during authorization. If you omit it, Claude requests every scope your protected resource metadata advertises in `scopes_supported`, plus `offline_access` if your authorization server metadata lists it, which can produce an over-broad consent prompt.

In the example server's `POST /mcp` handler, the load-bearing lines are the `PROTECTED_TOOLS` set, the `WWW_AUTHENTICATE` header value with its `resource_metadata` URL, and the gate that sends the `401` and returns before the SDK transport is created. Those lines are highlighted:

```ts src/index.ts {1,22-26,39-47} theme={null}
const PROTECTED_TOOLS = new Set(["get_my_orders"]); // tools that need the user's account

function callsProtectedTool(body: unknown): boolean {
  const messages = Array.isArray(body) ? body : [body];
  for (const msg of messages) {
    if (
      msg &&
      typeof msg === "object" &&
      (msg as { method?: unknown }).method === "tools/call"
    ) {
      const name = (msg as { params?: { name?: unknown } }).params?.name;
      if (typeof name === "string" && PROTECTED_TOOLS.has(name)) {
        return true;
      }
    }
  }
  return false;
}

// Claude starts sign-in only on HTTP 401 with this header.
// resource_metadata is where Claude looks up your authorization server.
const WWW_AUTHENTICATE =
  `Bearer error="invalid_token", ` +
  `error_description="Authentication required for this tool", ` +
  `resource_metadata="${BASE_URL}/.well-known/oauth-protected-resource/mcp", ` +
  `scope="orders:read"`;

async function handleMcpPost(req: Request, res: Response): Promise<void> {
  // The gate reads req.body, so mount express.json() on /mcp before this handler.
  // Refuse a request that it didn't parse.
  if (req.body === undefined) {
    res.sendStatus(415);
    return;
  }
  const token = extractBearer(req);
  const authed = await isTokenValid(token);

  // The gate. initialize, tools/list, and public tool calls fall through.
  if (!authed && callsProtectedTool(req.body)) {
    res
      .status(401)
      .set("WWW-Authenticate", WWW_AUTHENTICATE)
      .json({
        error: "invalid_token",
        error_description: "Authentication required for this tool",
      });
    return; // Return here, before the SDK, or the refusal turns into a 200 tool result.
  }

  const transport = new StreamableHTTPServerTransport({
    sessionIdGenerator: undefined,
    enableJsonResponse: true,
  });
  const mcp = buildMcpServer(authed ? "demo-user" : null);
  await mcp.connect(transport);
  await transport.handleRequest(req, res, req.body);
}

app.post("/mcp", (req, res) => {
  handleMcpPost(req, res).catch((err) => {
    console.error("mcp request error", err);
    if (!res.headersSent) {
      res.status(500).json({
        jsonrpc: "2.0",
        error: { code: -32603, message: "Internal error" },
        id: null,
      });
    }
  });
});
```

`initialize`, `tools/list`, and calls to `list_products` never hit the gate, so the connector is fully usable before sign-in. When the user already has a valid token, every request carries it, public or protected, and the gate does nothing.

The example server's `isTokenValid()` is a stub. In your server, replace it with real verification: either check the JWT signature, that `iss` matches your authorization server, that `aud` equals the `resource` value you advertise in your protected resource metadata, and `exp`, or use [RFC 7662](https://datatracker.ietf.org/doc/html/rfc7662) token introspection against your identity provider.

Refuse a token that was issued for another service, and return `false` for every token that fails the check. If `isTokenValid()` throws an error, the example answers `500`, even for public tools, and Claude starts sign-in only on a `401`.

#### Don't wrap the refusal in a 200 tool error

A successful HTTP response that wraps a tool error doesn't start sign-in. This is the shape to avoid:

```http theme={null}
HTTP/1.1 200 OK

{"jsonrpc":"2.0","result":{"isError":true,"content":[{"type":"text","text":"Please sign in"}]},"id":1}
```

> [!WARNING]
>
> A `200` with `isError: true` is an application-level tool failure. Claude passes the error text to the model as the tool result and moves on, and there is no auth prompt. Only a transport-level `401` causes Claude to pause the call, run the OAuth flow, and retry. A `403` triggers re-authentication only when accompanied by `WWW-Authenticate: Bearer error="insufficient_scope"` for [scope step-up](#ask-for-more-scope-with-403), and any other `403` is surfaced as a terminal error. If users are seeing "please sign in" text in the chat instead of a **Connect** button, the server is returning the wrong one.

### Serve the discovery documents

After the `401`, Claude needs to find out where to send the user to sign in, and nothing about your server is hard-coded in Claude. It fetches the `resource_metadata` URL from your `WWW-Authenticate` header, which serves your protected resource metadata: a small [RFC 9728](https://datatracker.ietf.org/doc/html/rfc9728) JSON document that names your MCP endpoint as the `resource` and lists the authorization server that issues tokens for it. Claude then fetches that authorization server's [RFC 8414](https://datatracker.ietf.org/doc/html/rfc8414) metadata to find its `/authorize` and `/token` endpoints.

On your server:

* Serve the protected resource metadata at `/.well-known/oauth-protected-resource/<your-mcp-path>`, the path-suffixed form clients try first when your MCP URL has a path such as `/mcp`, and at `/.well-known/oauth-protected-resource`
* Set `resource` to your MCP endpoint URL and `authorization_servers` to your real issuer

In the example server, one function builds the protected resource metadata document and two routes serve it. The `resource` and `authorization_servers` fields and the path-suffixed route are highlighted:

```ts src/index.ts {3-4,15} theme={null}
function protectedResourceMetadata() {
  return {
    resource: `${BASE_URL}/mcp`, // must match the MCP URL the user adds in Claude
    authorization_servers: [BASE_URL], // your issuer; the example is its own
    bearer_methods_supported: ["header"],
  };
}

app.get("/.well-known/oauth-protected-resource", (_req, res) => {
  res.json(protectedResourceMetadata());
});

// Path-suffixed variant per RFC 9728 section 3.1. Clients try this first
// when the resource URL has a path component (/mcp).
app.get("/.well-known/oauth-protected-resource/mcp", (_req, res) => {
  res.json(protectedResourceMetadata());
});
```

The example server acts as its own authorization server with stub `/authorize` and `/token` handlers. When you point `authorization_servers` at your real issuer, delete those stubs.

### Identify Claude with a client ID metadata document

Before your authorization server shows a consent screen, it has to know which app is asking. The example identifies Claude with a Client ID Metadata Document (CIMD), defined in [draft-ietf-oauth-client-id-metadata-document](https://datatracker.ietf.org/doc/draft-ietf-oauth-client-id-metadata-document/).

With CIMD, Claude's `client_id` is an HTTPS URL, and your authorization server fetches it during `/authorize` to read Claude's registration details. That means you don't register Claude ahead of time, keep a client database, or run a Dynamic Client Registration (DCR) endpoint.

Your `/authorize` endpoint should:

* Fetch the `client_id` URL and check that the document's own `client_id` field equals that URL
* Check the requested `redirect_uri` exactly against the document's `redirect_uris`, matching loopback URIs as [Match loopback redirect URIs without the port](#match-loopback-redirect-uris-without-the-port) describes. You can additionally require non-loopback `redirect_uris` to share the `client_id` URL's origin
* On the consent screen, name the host of the `client_id` URL as the app asking for access, not the document's `client_name`, because the document is self-asserted

Your authorization server advertises CIMD support in its own metadata, the [RFC 8414](https://datatracker.ietf.org/doc/html/rfc8414) document Claude fetches after reading `authorization_servers`. Serve it at the RFC 8414 well-known path, which for the example's issuer is `/.well-known/oauth-authorization-server`. In the example, the two values Claude checks before it uses CIMD are highlighted:

```ts src/index.ts {9,11} theme={null}
function authorizationServerMetadata() {
  return {
    issuer: BASE_URL,
    authorization_endpoint: `${BASE_URL}/authorize`,
    token_endpoint: `${BASE_URL}/token`,
    scopes_supported: ["profile", "orders:read"],
    response_types_supported: ["code"],
    grant_types_supported: ["authorization_code", "refresh_token"],
    token_endpoint_auth_methods_supported: ["none"], // Claude's CIMD client is a public client
    code_challenge_methods_supported: ["S256"],
    client_id_metadata_document_supported: true, // tells Claude it can send its client_id URL
  };
}
```

> [!NOTE]
>
> Claude normally selects CIMD only when the authorization-server metadata advertises both `client_id_metadata_document_supported: true` and `"none"` in `token_endpoint_auth_methods_supported`, and otherwise looks for a `registration_endpoint`. The second property is required because Claude's CIMD client authenticates as a public client with `token_endpoint_auth_method: "none"` in that case, so the token endpoint must accept [PKCE](https://datatracker.ietf.org/doc/html/rfc7636)-only requests without a client secret. If the metadata lists `private_key_jwt`, Claude can present a second, confidential metadata document instead, as [DCR and CIMD details](/docs/connectors/building/authentication#dcr-and-cimd-details) describes.

If you move to a real issuer, keep `client_id_metadata_document_supported: true` in that issuer's metadata if you want registration-free onboarding for Claude clients.

#### Match loopback redirect URIs without the port

Claude Code is a native client, and native apps bind an ephemeral port at runtime, so the `redirect_uri` Claude Code sends carries a port your `redirect_uris` check can't know in advance. When you compare a requested `redirect_uri` against the document:

* Compare loopback IP values such as `http://127.0.0.1/…` and `http://[::1]/…` with the port ignored, per [RFC 8252 section 7.3](https://datatracker.ietf.org/doc/html/rfc8252#section-7.3)
* Apply the same port-agnostic match to `http://localhost/…`. RFC 8252 section 8.3 discourages `localhost`, but Claude Code declares it in its CIMD, so accept it for compatibility

### Ask for more scope with 403

When a signed-in user calls a tool that needs a scope their token lacks, your server can ask Claude to re-authorize them instead of failing the call. This is the MCP specification's [Step-Up Authorization Flow](https://modelcontextprotocol.io/specification/2025-11-25/basic/authorization#step-up-authorization-flow). From the same gate in your HTTP handler, return `403 Forbidden` with a [`WWW-Authenticate`](https://datatracker.ietf.org/doc/html/rfc6750#section-3.1) challenge that names the scopes:

```http theme={null}
HTTP/1.1 403 Forbidden
WWW-Authenticate: Bearer error="insufficient_scope", scope="orders:write"
```

Claude prompts the user to re-authorize and, on consent, retries the same tool call with the new token. The scopes Claude requests on that re-authorization are the union of two sources:

* **Your `403` challenge**: the scopes named in its `scope` parameter. List every scope the user still needs alongside the newly required ones, not only the one that's missing, because scopes the user picked up in an earlier step-up aren't reliably carried forward into the next one. This is the [MCP spec's recommended approach](https://modelcontextprotocol.io/specification/2025-11-25/basic/authorization#runtime-insufficient-scope-errors), and it avoids depending on the client to remember the rest
* **Your discovery scope**: the `scope` parameter on your initial `401` `WWW-Authenticate` response, or your protected resource metadata's `scopes_supported` if you don't send one

If your `403` carries `error="insufficient_scope"` but omits the `scope` parameter, Claude still recognizes step-up and runs its normal scope selection: the discovery-time `WWW-Authenticate` scope first, then your protected resource metadata's `scopes_supported`, then the authorization server metadata's `scopes_supported`.

### Allow for discovery caching

After you change `scopes_supported` or any other discovery field, allow about five minutes before Claude uses the new values. Claude caches your protected resource metadata and the authorization-server metadata it points to globally, keyed by URL, with a staleness window of about five minutes by default.

How the cache is keyed and refreshed decides when a change reaches your users:

* **One cache entry per server URL**: all Claude users connecting to the same server URL share a single entry, and distinct URLs, such as staging versus production, cache independently. There is no per-user expiry to wait for
* **Lazy refresh**: the first authorization that successfully re-runs discovery after the window has elapsed picks up the new value, and it then propagates to everyone
* **Stale on failure**: if a refresh fails, Claude serves the stale entry and tries again on a later request, so an unreachable discovery endpoint doesn't immediately break existing connections. It only delays the change

## Test the lazy-auth path

You can confirm the public and protected paths with `curl` and Claude Code against your own server before connecting it to Claude as a custom connector, then check the sign-in prompt in a conversation. The commands below use `http://localhost:3000/mcp` as the server URL and the example's tool names; substitute your own.

**1. Call a public tool without a token**

In a terminal, send a `tools/call` for a public tool with no `Authorization` header, with `-i` so the status line prints:

```bash theme={null}
curl -si http://localhost:3000/mcp \
  -H 'Content-Type: application/json' \
  -H 'Accept: application/json, text/event-stream' \
  -d '{"jsonrpc":"2.0","id":1,"method":"tools/call","params":{"name":"list_products","arguments":{}}}'
```

The server answers `200 OK` with the JSON-RPC tool result and no `WWW-Authenticate` header.

**2. Call a protected tool without a token**

Send the same request for a protected tool:

```bash theme={null}
curl -si http://localhost:3000/mcp \
  -H 'Content-Type: application/json' \
  -H 'Accept: application/json, text/event-stream' \
  -d '{"jsonrpc":"2.0","id":2,"method":"tools/call","params":{"name":"get_my_orders","arguments":{}}}'
```

The server answers `401 Unauthorized` with a `WWW-Authenticate` header carrying `resource_metadata`. If you see `200` with `isError: true` instead, your server is returning a tool error rather than failing the HTTP request.

**3. Check both paths from Claude Code**

If you have [Claude Code](https://code.claude.com/docs/en/setup) installed and signed in, you can see how a Claude client treats each path before you set up a tunnel, because Claude Code connects to a `localhost` server directly. In your terminal, from your server's project folder, add the server:

```bash theme={null}
claude mcp add --transport http authtest http://localhost:3000/mcp
```

Then check the connection:

```bash theme={null}
claude mcp list
```

The list shows `authtest: http://localhost:3000/mcp (HTTP) - ✔ Connected` with no sign-in, because connecting and listing tools never reach the gate. Next, have Claude call the public tool with [`claude -p`](https://code.claude.com/docs/en/headless), which sends one prompt and prints the answer:

```bash theme={null}
claude -p "List the products from the authtest server." --allowedTools mcp__authtest__list_products
```

Claude reports the products and no sign-in prompt appears. Run the same command asking for your orders with `--allowedTools mcp__authtest__get_my_orders`. The tool result Claude receives is `MCP server "authtest" needs you to sign in again (run /mcp to re-authenticate)` rather than order data.

To sign in from Claude Code, run `/mcp` in an interactive session as [Authenticate with remote MCP servers](https://code.claude.com/docs/en/mcp#authenticate-with-remote-mcp-servers) describes. When you're done testing, run `claude mcp remove authtest`.

**4. Add the server to Claude as a custom connector**

Claude reaches custom connectors from Anthropic's infrastructure, so `localhost` isn't reachable directly. To add a local server:

1. Expose the server over a public HTTPS tunnel, such as `cloudflared tunnel --url http://localhost:3000` or `ngrok http 3000`. Keep the tunnel up only while you test, because it exposes your local server publicly and the example's `/authorize`, `/token`, and `isTokenValid()` are stubs that treat anyone as signed in.
2. In Claude, go to the [Connectors directory](https://claude.ai/customize/connectors) and select **Add**, then **Add custom connector**.
3. Enter the tunnel's `/mcp` URL.

See [Test a local server](/docs/connectors/building/testing#test-a-local-server) for details. If your app comes from the SDK's `createMcpExpressApp()`, that section also shows the `allowedHosts` option you need before requests through the tunnel succeed.

**5. Try both paths in a conversation**

1. Ask Claude to list products. No sign-in prompt appears.
2. Ask for your orders. The inline **Connect** card appears, and after you authenticate the same call completes.

## Next steps

* [Authentication for connectors](/docs/connectors/building/authentication): check the OAuth requirements your authorization server must meet, including redirect URIs and token refresh
* [Enterprise Managed Auth](/docs/connectors/building/enterprise-managed-auth): let Claude answer the same `401` with a silent token exchange for organizations that set up auto-connect for your connector
* [Test your connector](/docs/connectors/building/testing): expose the server through a tunnel and add it as a custom connector
* [Troubleshoot your connector](/docs/connectors/building/troubleshooting): diagnose discovery and authorization failures