# Manage your directory listing
Source: https://claude.com/docs/connectors/building/managing-your-listing

Track submissions, monitor server health and usage metrics, and edit your directory listing

Organizations that submit a connector to the [directory](/docs/connectors/directory) get a submissions dashboard in the developer portal at [claude.ai/directory/manage](https://claude.ai/directory/manage). This page is for connector authors who have already [submitted a connector](/docs/connectors/building/submission). Use the dashboard to [track a submission through review](#track-submission-status), [monitor your published server's health and usage](#server-health-and-usage-metrics), and [edit your listing](#edit-your-listing).

> [!NOTE]
>
> This page covers directory-listed remote MCP servers. The dashboard shows only your own organization's submissions. Custom connectors and local servers packaged as desktop extensions don't appear here.

## Access the dashboard

The dashboard uses the same access as submitting. [Who can submit to the directory](/docs/directory/publish#confirm-you-can-submit-to-the-directory) lists the plan and role requirements. That access covers everything on this page: viewing submissions, metrics, and reviewer feedback, and editing and submitting listings.

## Track submission status

The dashboard lists each of your organization's submissions with its current status. [Track your submission](/docs/directory/submission-status#mcp-connector-statuses) says what each status means and who acts next. Open a submission to see its full details and any reviewer feedback. When Anthropic requests changes, the feedback appears on the submission's detail page, where you address it and resubmit.

A published connector is listed with the **Community** label by default. [Connector verification](/docs/connectors/verification#list-your-own-connector) explains how a listing becomes Verified.

## Server health and usage metrics

Once your server is published, its **Overview** and **Usage** tabs in the developer portal show a health badge, topline usage numbers, an error breakdown, and usage by product and by tool.

> [!NOTE]
>
> Metrics are in beta. They're computed daily from directory usage and can lag by up to 24 hours. Time windows with fewer than 5 calls, per-tool rows with fewer than 5 calls, and per-product rows with fewer than 50 calls are omitted.

### Review what the metrics cover

All of the metrics on this page measure traffic from Claude: claude.ai, Claude Desktop, Claude Code, and other Claude surfaces. Connections that people make to your server from other MCP clients, and local servers that run on a user's own machine, aren't visible to Anthropic and aren't counted. Your own server logs can therefore show activity that this page doesn't.

Tool call totals, error rates, and latency are measured at Anthropic's HTTP connector proxy. The **Used a tool** count and directory rank are measured from the MCP message stream, which covers both the HTTP and legacy WebSocket transports. If users reach your server only over the legacy WebSocket transport, you'll still see the **Used a tool** count and a directory rank, but no tool call totals, error rates, or latency data.

### Health

The health badge summarizes your server's recent reliability as one of these statuses:

| Status | Meaning |
| - | - |
| **Healthy** | Request errors are 2% or less of tool calls in the last 30 days |
| **Worth a look** | Request errors are above 2% |
| **Degraded** | Request errors are above 5% |
| **Not enough data** | Request errors haven't been measured yet; metrics update daily |
| **Not live** | The server isn't published yet, and health appears after publication |

Request errors include tool calls rejected for authentication problems and exclude errors a tool returns in its own result.

### Topline metrics

The topline metric cards summarize your server's reach, usage, and reliability over the last 30 days:

* **Directory rank**: your position among published directory servers, highest first, ranked by the number of distinct Claude accounts that sent your server any MCP message in the last 30 days. Every MCP message counts toward the ranking, including `initialize` and `tools/list`, and it includes accounts whose connection attempt never finished authenticating, which is a broader population than the **Used a tool** card counts. A **Trending** tag marks servers in the top 10 by recent growth in that same message-based count
* **Used a tool**: the number of distinct Claude accounts that made at least one tool call (`tools/call`) to your server in the last 30 days. Accounts that only attempted to connect, or connected and browsed your tools without calling one, aren't counted. The renamed metric counts only accounts that actually used your tools, so it's usually much smaller than the number the old card showed
* **Tool calls (30d)**: the number of `tools/call` requests Anthropic received for your server in the last 30 days. Protocol messages such as `initialize` and `tools/list` aren't counted here. This is a count of requests, not of users, so retries are included, as are requests that were turned away for authentication problems
* **Error rate (30d)**: of those tool calls, the fraction that either failed at the request level, for example with a 5xx response or a timeout, or returned an MCP tool result with `isError: true`. Tool-call requests that were turned away for authentication problems aren't counted as errors, but they are included in the total number of tool calls that the rate is measured against. Shown with the most common error types

### Error breakdown

A table breaks errors out over 1-day, 7-day, and 30-day windows: total calls, overall error rate, tool versus request error rates, HTTP 4xx and 5xx rates, and the top error types in each window.

### Usage by product

A per-product table shows 7-day calls, error rate, and p50/p95/p99 latency, broken down by the Claude product the calls came from, such as claude.ai, Claude Desktop, Claude Code, and Cowork. Only a fixed set of Claude surfaces is shown, and Anthropic's own internal monitoring traffic is excluded.

Because the per-product table covers a shorter window, drops low-volume rows, shows only a fixed set of Claude surfaces, and excludes internal monitoring traffic, its call counts won't add up to the 30-day **Tool calls** total.

A high error rate on a single product may reflect a client-side issue on Anthropic's end rather than a problem with your server.

### Usage by tool

A per-tool table shows 7-day calls, the overall error rate, and the tool-result error rate for your top 15 tools by call volume.

## Edit your listing

You edit a published listing from its submission detail page in the dashboard. You can change these fields directly:

* **Listing metadata**: tagline, description, categories, tool and prompt names, documentation and privacy policy links, support contact, and icon
* **Company details**: company name and website
* **Display name**: editable, but changing the name of a published server affects existing users and requires re-review

Save your edits as you go, then submit them for review. Submitted changes show as pending until a reviewer approves them, and you can discard pending changes before they're approved.

The URL slug is locked. It's permanent after publication because it determines your listing URL.

To change how users sign in, including the OAuth client ID and secret that Anthropic holds, go to **Connection & authentication** on the listing's submission detail page and click **Edit authentication** or **Author authentication**, whichever the section shows. [Enter your OAuth client in the developer portal](/docs/connectors/building/authentication#enter-your-oauth-client-in-the-developer-portal) covers the client fields.

To add or remove the hosts that your connector uses for file uploads and downloads, open your connector and go to **File hosts** on the **Settings** tab. [Request approval for your hosts](/docs/connectors/building/files#request-approval-for-your-hosts) covers the steps and what Anthropic approves.

For other edits or escalations, email `mcp-review@anthropic.com`.

## Next steps

* [After publishing](/docs/connectors/building/after-publishing): release updates to your server, and delist
* [Connector verification](/docs/connectors/verification#list-your-own-connector): see how a Community listing becomes Verified
* [Troubleshoot your connector](/docs/connectors/building/troubleshooting): diagnose the errors behind a degraded health badge or high error rate