# Model Context Protocol (MCP)
Source: https://claude.com/docs/connectors/building/mcp

Get oriented to the Model Context Protocol, the open standard behind Claude's connectors: local and remote servers, tools, resources, and prompts.

The Model Context Protocol (MCP) is an open standard created by Anthropic for AI applications to connect with tools and data sources. When you build an MCP server and someone adds it to Claude, they see it as a [connector](/docs/connectors/getting-started).

This page is a short orientation for developers who are new to MCP. The [MCP documentation](https://modelcontextprotocol.io/docs) is the source of truth for building MCP servers, and [Build an MCP server for Claude](/docs/connectors/building/index) lists what Claude's client supports once you're ready to build.

## Understand what MCP provides

MCP gives AI assistants like Claude a standardized way to do the following:

* Connect to external tools and services
* Access data from various sources
* Perform actions on behalf of users
* Maintain security and user control

## Understand how MCP servers work

An MCP server runs either on the user's device or on the internet, and exposes tools, resources, and prompts to Claude.

### Local and remote servers

Where the server runs determines which integrations it suits.

| Type | Description | Use case |
| - | - | - |
| Local MCP | Runs on the user's device | Desktop integrations, local tools |
| Remote MCP | Hosted on the internet | Web services, cloud applications |

### Tools, resources, and prompts

A server exposes its capabilities to Claude as tools, resources, and prompts:

* **Tools**: actions Claude can perform, such as search, create, and modify
* **Resources**: data Claude can access, such as files, documents, and records
* **Prompts**: predefined interactions for specific tasks

## Security model

Users stay in control of each connector, and every tool declares whether it can change data.

### User control

Each person who uses your connector keeps these controls:

* They authenticate each connector individually
* Their permissions mirror their access on the external service
* They can disconnect at any time

### Tool hints

All MCP tools must declare both of these annotations:

* [`readOnlyHint`](https://modelcontextprotocol.io/specification/latest/schema#toolannotations-readonlyhint): the tool only reads data
* [`destructiveHint`](https://modelcontextprotocol.io/specification/latest/schema#toolannotations-destructivehint): the tool can modify or delete data

Claude and users read these hints to understand what actions a tool can take.

## Build with MCP

The [MCP documentation](https://modelcontextprotocol.io/docs) is the source of truth for building MCP servers. Start from these resources:

* Open specification at [modelcontextprotocol.io](https://modelcontextprotocol.io)
* [TypeScript SDK](https://github.com/modelcontextprotocol/typescript-sdk) and [Python SDK](https://github.com/modelcontextprotocol/python-sdk)
* Cloudflare hosting support with OAuth

Organizations can [submit MCP servers](/docs/connectors/building/submission) to the Connectors Directory for broader availability.

## Next steps

* [Build an MCP server for Claude](/docs/connectors/building/index): the transports, authentication, protocol features, and limits Claude's client supports
* [Authentication for connectors](/docs/connectors/building/authentication): OAuth requirements and supported auth types
* [MCP in Claude Code](https://code.claude.com/docs/en/mcp): connect MCP servers to Claude Code from the command line
* [Submitting to the Connectors Directory](/docs/connectors/building/submission): review requirements and submit your connector