# Build a desktop extension with MCPB
Source: https://claude.com/docs/connectors/building/mcpb

Package a local MCP server as a single-click .mcpb install for Claude Desktop: when to build one, the CLI quickstart, manifest.json, and how users install it.

An MCP Bundle (`.mcpb`) is a zip archive containing a local MCP server and a `manifest.json`, which Claude Desktop installs in a single click the way a browser installs an extension. The server runs on the user's machine over stdio, so it can reach local files, locally installed tools, and systems behind the user's firewall without any cloud infrastructure.

This page is for developers packaging a local MCP server for Claude Desktop, whether for internal use or private distribution. It covers when to choose MCPB over a remote server, building and packing the bundle, the manifest, and how users install the result.

For a directory listing, build a remote MCP server, which reaches people on every surface, or include the local server in a plugin, as [Decide what to include in your plugin](/docs/connectors/building/what-to-build) explains.

> [!NOTE]
>
> * If you're building a remote server, see [Build an MCP server for Claude](/docs/connectors/building/index)
> * If you're deploying desktop extensions across a Team or Enterprise organization, see [Manage desktop extensions for your organization](/docs/connectors/custom/desktop-extensions-admin)

## Decide when to build an MCPB

An MCPB has these characteristics:

* Runs locally on the user's machine
* Communicates via stdio transport
* Bundles all dependencies
* Works offline
* No OAuth required

MCPBs run on the user's machine via stdio with access to local and internal resources. Remote connectors run on your servers via HTTPS and are accessed through Anthropic's infrastructure. Organizations commonly build MCPBs as secure proxies to internal MCP servers, for internal documentation access, and to connect development tools while preserving their security architecture.

See the [MCPB repository](https://github.com/modelcontextprotocol/mcpb) for the complete specification and the [Desktop Extensions blog post](https://www.anthropic.com/engineering/desktop-extensions) for an architecture overview.

### Choose between MCPB and a remote connector

The table lists the needs that point to each option.

| Choose MCPB when you need | Choose a remote connector when you need |
| - | - |
| Access to systems behind your firewall, such as your issue tracker, internal wikis, and private databases | Cloud services and public APIs with centralized infrastructure |
| Authentication via existing SSO and browser sessions, no token management | OAuth flows with server-side token management |
| Zero-trust compliance inside corporate network boundaries | Distribution across Claude on web, mobile, and desktop |
| Direct filesystem access for code editing and Git operations | Centralized updates pushed to all users |
| Integration with locally installed tools, such as Docker, IDEs, and databases | Public-facing integrations used by multiple organizations |
| Hardware integration and desktop application control | |
| Privacy-sensitive operations that should not leave the user's machine | |
| One-click install with bundled Node.js runtime, no dependencies to manage | |
| No cloud infrastructure, VPN configuration, or firewall rules | |
| Organization-level admin controls, such as custom uploads and allowlists | |
| Full control over authentication, authorization, and audit logs | |

## Build the bundle

You write a stdio MCP server, generate a manifest with the MCPB CLI, and pack both into a `.mcpb` file. Choose the language and target platforms before you start.

### Choose a language

Node.js is strongly recommended, for these reasons:

* Included with Claude Desktop on macOS and Windows, so users need no separate runtime
* Best compatibility and reliability with Claude Desktop
* Extensive MCP SDK support

### Platform support

Claude Desktop runs on macOS (`darwin`) and Windows (`win32`). Specify supported platforms in the `compatibility` section of your `manifest.json`. Test on both platforms even if you primarily develop on one.

See the [manifest spec compatibility section](https://github.com/modelcontextprotocol/mcpb/blob/main/MANIFEST.md#compatibility) for platform and runtime requirement details.

### Create and pack the bundle

The MCPB CLI generates the manifest and packs the bundle.

**1. Install the MCPB CLI**

```bash theme={null}
npm install -g @anthropic-ai/mcpb
```

**2. Create your MCP server**

Build a stdio MCP server using the [MCP SDK](https://www.npmjs.com/package/@modelcontextprotocol/sdk).

**3. Generate the manifest**

```bash theme={null}
mcpb init
```

**4. Bundle**

```bash theme={null}
mcpb pack
```

**5. Install and test in Claude Desktop**

Double-click the generated `.mcpb` file.

For detailed implementation guidance, see the [MCPB repository](https://github.com/modelcontextprotocol/mcpb), the [examples directory](https://github.com/modelcontextprotocol/mcpb/tree/main/examples) including a Hello World, and the [README "For Bundle Developers" section](https://github.com/modelcontextprotocol/mcpb/blob/main/README.md).

> [!WARNING]
>
> Before distributing your MCPB, review the testing and best-practices guidance in the MCPB README to ensure quality.

## Configure manifest.json

The `manifest.json` file is required metadata describing what your MCPB does, how to run it, which tools it provides, and what configuration it needs. These references document it:

| Reference | Contents |
| - | - |
| [MCPB Manifest Spec](https://github.com/modelcontextprotocol/mcpb/blob/main/MANIFEST.md) | Full schema with all fields |
| [Example manifests](https://github.com/modelcontextprotocol/mcpb/tree/main/examples) | Real-world implementations |
| [CLI documentation](https://github.com/modelcontextprotocol/mcpb/blob/main/CLI.md) | Command reference |

### Add an icon

Icons are optional but recommended. Place `icon.png` in your bundle root and reference it in `manifest.json`. The icon must meet these requirements:

| Requirement | Value |
| - | - |
| File name | `icon.png`, or a custom path |
| Size | 512×512px recommended, 256×256px minimum |
| Format | PNG with transparency |
| Location | Bundle root or specified path |

You can also provide multiple icon variants for different sizes and for light and dark themes. See the [manifest spec icons section](https://github.com/modelcontextprotocol/mcpb/blob/main/MANIFEST.md#icons) for variant syntax and best practices.

### User configuration

Define a `user_config` section in `manifest.json` and Claude Desktop automatically generates a settings UI for your extension. The [manifest spec user configuration section](https://github.com/modelcontextprotocol/mcpb/blob/main/MANIFEST.md#user-configuration) covers the full schema, configuration types, validation constraints, sensitive-data handling, and multi-select patterns.

## Distribute your MCPB

Users install the `.mcpb` file themselves in Claude Desktop. Desktop extension listings in the directory are deprecated, and the directory no longer accepts MCPB submissions. To distribute a local MCP server through the directory, include it in a [plugin](/docs/plugins/overview).

### Understand how users install your MCPB

Users can install your MCPB in any of these ways:

* Double-click the `.mcpb` file
* Drag and drop the `.mcpb` file into the Claude Desktop window
* In Claude Desktop, go to **Settings > Extensions > Advanced settings > Install Extension…** and select the `.mcpb` file

Each of these install methods opens an installation UI where the user reviews extension details and permissions, configures required settings, grants permissions, and completes installation. Installation is per-user, so each user installs separately on their own system.

See [Install a local connector in the desktop app](/docs/connectors/custom/add-unlisted#install-a-local-connector-in-the-desktop-app) for the steps your users follow. See [Manage desktop extensions for your organization](/docs/connectors/custom/desktop-extensions-admin) for Team and Enterprise controls, such as uploads, the allowlist, and device keys.

## Get help with MCPB

* [MCPB GitHub issues](https://github.com/modelcontextprotocol/mcpb/issues): bug reports and feature requests
* [MCP specification repo](https://github.com/modelcontextprotocol/modelcontextprotocol): protocol questions
* [Claude support](https://support.claude.com/en/articles/9015913-how-to-get-support): general Claude Desktop support

## Related resources

These external references cover the MCPB format, the MCP protocol, and Claude Desktop.

### MCPB framework

* [MCPB repository](https://github.com/modelcontextprotocol/mcpb): complete specification and tools
* [MCPB Manifest Spec](https://github.com/modelcontextprotocol/mcpb/blob/main/MANIFEST.md): full manifest schema
* [MCPB CLI documentation](https://github.com/modelcontextprotocol/mcpb/blob/main/CLI.md): command reference
* [MCPB examples](https://github.com/modelcontextprotocol/mcpb/tree/main/examples): reference implementations

### MCP protocol

* [MCP specification](https://modelcontextprotocol.io/docs/getting-started/intro): protocol documentation
* [MCP quickstart](https://modelcontextprotocol.io/docs/develop/build-server): getting-started guide
* [TypeScript SDK](https://github.com/modelcontextprotocol/typescript-sdk): Node.js implementation
* [Python SDK](https://github.com/modelcontextprotocol/python-sdk): Python implementation

### Claude Desktop

* [Release notes](https://support.claude.com/en/articles/12138966-release-notes): version updates
* [Desktop Extensions blog](https://www.anthropic.com/engineering/desktop-extensions): architecture overview

## Next steps

* [Manage desktop extensions for your organization](/docs/connectors/custom/desktop-extensions-admin): upload an extension for a Team or Enterprise organization and limit which ones members install
* [Submit your plugin](/docs/plugins/submit): list a plugin that includes your local MCP server in the directory