# Build your first MCP server for Claude
Source: https://claude.com/docs/connectors/building/quickstart

Build a minimal MCP server with one tool in JavaScript, run it on your machine, and connect it to Claude Code so Claude calls your tool.

An MCP server is a program that gives Claude tools it can call, and people who use Claude see it as a connector. In this quickstart you write one in about 50 lines of JavaScript with no build step: a server with a single `roll_dice` tool that runs on your machine, which you then connect to [Claude Code](https://code.claude.com/docs/en/setup), Anthropic's command-line coding tool, and watch Claude call. At the end you have a working server you understand line by line, ready to grow into your own product's tools, wrap in a [plugin](/docs/plugins/quickstart), or host for people on claude.ai.

This quickstart is for developers who haven't built an MCP server before and want to see every piece working before they add authentication, hosting, and real tools.

> [!NOTE]
>
> * If you already have a server and want to know what Claude's client supports, see [Build an MCP server for Claude](/docs/connectors/building/index)
> * If your server is running and you want to try it in Claude, see [Test your connector](/docs/connectors/building/testing)
> * If you want to package skills and an existing connector rather than write a server, see [Build your first plugin](/docs/plugins/quickstart)

## Before you begin

Check that you have each of these:

* **Node.js 18 or later**: run `node --version` to check. The steps on this page were verified with Node.js 22
* **npm**: included with Node.js
* **Claude Code**: [install Claude Code](https://code.claude.com/docs/en/setup) and sign in. You use it in the last part to connect to the server and call the tool, and `claude -p` needs a signed-in account to send the prompt
* **Two terminal windows**: one keeps the server running while you run commands in the other

## Create the project

The project is a folder with a `package.json` and two dependencies: the [MCP TypeScript SDK](https://github.com/modelcontextprotocol/typescript-sdk), which also works from plain JavaScript, and `zod`, which the SDK uses to describe tool inputs.

**1. Make a folder for the server**

In your terminal, create a folder named `mcp-quickstart` and move into it. Every later command on this page runs from this folder:

```bash theme={null}
mkdir mcp-quickstart
cd mcp-quickstart
```

**2. Create package.json**

Create a default `package.json`, then set `"type": "module"` in it so Node.js treats the project's files as ES modules:

```bash theme={null}
npm init -y
npm pkg set type=module
```

**3. Install the SDK**

Install the SDK and `zod`. You don't install a web framework separately, because the SDK depends on Express and gives you a ready-made app for it:

```bash theme={null}
npm install @modelcontextprotocol/sdk zod
```

To confirm what installed, run `npm ls --depth=0`. The output lists the two packages and their versions:

```text theme={null}
mcp-quickstart@1.0.0 /path/to/mcp-quickstart
+-- @modelcontextprotocol/sdk@1.30.1
`-- zod@4.6.5
```

This page was verified with those versions.

## Write the server

The whole server is one file. Create `server.mjs` in the `mcp-quickstart` folder and paste in the code below.

The highlighted lines matter most: the `McpServer` that Claude connects to, the `registerTool` call that describes `roll_dice` and its inputs, and the `/mcp` route that receives each request over Streamable HTTP.

```js server.mjs {7,10-19,31-38} theme={null}
import { McpServer } from '@modelcontextprotocol/sdk/server/mcp.js';
import { StreamableHTTPServerTransport } from '@modelcontextprotocol/sdk/server/streamableHttp.js';
import { createMcpExpressApp } from '@modelcontextprotocol/sdk/server/express.js';
import { z } from 'zod';

function buildServer() {
  const server = new McpServer({ name: 'quickstart-server', version: '1.0.0' }); // the name Claude sees

  // One tool: its name, the description Claude reads to decide when to call it, and its inputs.
  server.registerTool(
    'roll_dice',
    {
      title: 'Roll dice',
      description: 'Roll `count` dice with `sides` sides each. Returns each roll and the total.',
      inputSchema: {
        sides: z.number().int().min(2).max(100).describe('Number of sides per die (2-100)'),
        count: z.number().int().min(1).max(10).default(1).describe('How many dice to roll (1-10)'),
      },
    },
    // Runs when Claude calls the tool. The text you return is what Claude reads.
    async ({ sides, count }) => {
      const rolls = Array.from({ length: count }, () => 1 + Math.floor(Math.random() * sides));
      const total = rolls.reduce((a, b) => a + b, 0);
      return { content: [{ type: 'text', text: `Rolled ${count}d${sides}: [${rolls.join(', ')}] total=${total}` }] };
    },
  );
  return server;
}

// Streamable HTTP: every MCP message arrives as a POST to /mcp. Stateless, so each request gets a fresh server.
const app = createMcpExpressApp(); // Express app with JSON parsing and localhost protection built in
app.post('/mcp', async (req, res) => {
  const server = buildServer();
  const transport = new StreamableHTTPServerTransport({ sessionIdGenerator: undefined }); // undefined = no sessions
  res.on('close', () => { transport.close(); server.close(); });
  await server.connect(transport);
  await transport.handleRequest(req, res, req.body);
});
const notAllowed = (req, res) => res.status(405).json({ jsonrpc: '2.0', error: { code: -32000, message: 'Method not allowed.' }, id: null });
app.get('/mcp', notAllowed);
app.delete('/mcp', notAllowed);

const PORT = Number(process.env.PORT ?? 3000);
app.listen(PORT, '127.0.0.1', (err) => { // Express 5 reports a taken port here instead of throwing
  if (err) { console.error(`failed to listen on ${PORT}: ${err.message}`); process.exit(1); }
  console.log(`quickstart-server listening on http://localhost:${PORT}/mcp`);
});
```

Each part of the file has one job:

* **`McpServer`**: the object that speaks MCP. Its `name` and `version` are what a client sees when it connects
* **`registerTool`**: adds `roll_dice`. A tool is a function your server offers to Claude, and Claude decides when to call it from the `description`. The `inputSchema` tells the client that `sides` is a whole number from 2 to 100 and that `count` is optional and defaults to 1
* **The handler**: rolls the dice and returns one text block. Whatever you put in `content` is the tool result Claude reads
* **The `/mcp` route**: the SDK's Express app listens on `127.0.0.1:3000`, and each POST to `/mcp` is one MCP request. The server keeps no session between requests, which is the simplest shape and enough for tools like this one
* **The `listen` callback**: prints the address when the server is up, or the reason and exits if the port is already in use

## Run and test the server

Before you involve Claude, start the server and send it MCP requests yourself with `curl`, so you know it works on its own.

**1. Start the server**

In your first terminal, from the `mcp-quickstart` folder, start the server:

```bash theme={null}
node server.mjs
```

It prints the address it's listening on and keeps running:

```text theme={null}
quickstart-server listening on http://localhost:3000/mcp
```

Leave this terminal open. If you see `failed to listen on 3000` instead, another program is using the port. Stop that program and run the command again.

**2. List the server's tools**

In your second terminal, ask the server what tools it has. This is the same `tools/list` request Claude sends when it connects. The `Accept` header is required, and the server answers `406 Not Acceptable` without it:

```bash theme={null}
curl -sS -X POST http://localhost:3000/mcp \
  -H 'Content-Type: application/json' \
  -H 'Accept: application/json, text/event-stream' \
  -d '{"jsonrpc":"2.0","id":2,"method":"tools/list","params":{}}'
```

The reply is one server-sent event whose `data` line lists `roll_dice` with the title, description, and input schema you wrote. The `inputSchema` object is shortened to `...` here:

```text theme={null}
event: message
data: {"result":{"tools":[{"name":"roll_dice","title":"Roll dice","description":"Roll `count` dice with `sides` sides each. Returns each roll and the total.","inputSchema":{...},"execution":{"taskSupport":"forbidden"}}]},"jsonrpc":"2.0","id":2}
```

**3. Call the tool**

Call `roll_dice` directly with three 20-sided dice, which is the `tools/call` request Claude sends when it uses the tool:

```bash theme={null}
curl -sS -X POST http://localhost:3000/mcp \
  -H 'Content-Type: application/json' \
  -H 'Accept: application/json, text/event-stream' \
  -d '{"jsonrpc":"2.0","id":3,"method":"tools/call","params":{"name":"roll_dice","arguments":{"sides":20,"count":3}}}'
```

The `data` line carries the text your handler returned, with your own random rolls:

```text theme={null}
event: message
data: {"result":{"content":[{"type":"text","text":"Rolled 3d20: [16, 10, 20] total=46"}]},"jsonrpc":"2.0","id":3}
```

## Connect the server to Claude Code

With the server answering on its own, register it with Claude Code and have Claude call the tool from a prompt. Run these commands in your second terminal from the `mcp-quickstart` folder, because `claude mcp add` saves the server for the current project folder by default, and Claude Code only sees it when you run from that same folder.

**1. Add the server to Claude Code**

Register the server under the name `quickstart`, with the HTTP transport and the local URL:

```bash theme={null}
claude mcp add --transport http quickstart http://localhost:3000/mcp
```

Claude Code confirms where it saved the entry:

```text theme={null}
Added HTTP MCP server quickstart with URL: http://localhost:3000/mcp to local config
```

**2. Check the connection**

List your servers. Claude Code connects to each one to check its health:

```bash theme={null}
claude mcp list
```

A working server shows as connected:

```text theme={null}
Checking MCP server health…

quickstart: http://localhost:3000/mcp (HTTP) - ✔ Connected
```

If it shows an error instead, check that `node server.mjs` is still running in the first terminal.

**3. Ask Claude to roll dice**

Send Claude one prompt with [`claude -p`](https://code.claude.com/docs/en/headless), which runs a single prompt without opening an interactive session and prints the answer. Claude Code names MCP tools `mcp__<server>__<tool>`, so your tool is `mcp__quickstart__roll_dice`, and `--allowedTools` lets Claude call it without stopping to ask you:

```bash theme={null}
claude -p "Roll three 20-sided dice using the quickstart server and tell me each roll and the total." \
  --allowedTools "mcp__quickstart__roll_dice"
```

Claude calls your server and reports the rolls it got back:

```text theme={null}
Rolled 3d20 via the quickstart server:

- Roll 1: **12**
- Roll 2: **4**
- Roll 3: **5**

**Total: 21**
```

**4. Confirm the tool ran**

To see the tool call itself rather than Claude's summary of it, run the same prompt with streaming JSON output. `--output-format stream-json` needs `--verbose` alongside it:

```bash theme={null}
claude -p "Roll three 20-sided dice using the quickstart server and tell me each roll and the total." \
  --allowedTools "mcp__quickstart__roll_dice" \
  --output-format stream-json --verbose
```

The output is one JSON object per line, and other tool calls can appear before yours. Look for the `tool_use` block whose `name` is `mcp__quickstart__roll_dice`, carrying the arguments Claude chose, and the `tool_result` block after it carrying your server's text, shown here with the surrounding fields removed:

```text theme={null}
{"type":"tool_use","name":"mcp__quickstart__roll_dice","input":{"count":3,"sides":20}, ...}
{"type":"tool_result","content":[{"type":"text","text":"Rolled 3d20: [9, 14, 5] total=28"}], ...}
```

In an interactive `claude` session you can ask the same thing in your own words. Without `--allowedTools`, Claude Code asks for your permission before it calls `roll_dice`.

## Put the server in front of claude.ai users

Claude Code reached your server because both run on your machine. When someone adds a connector by URL on claude.ai, in the Claude desktop and mobile apps, or in Cowork, Claude connects to it from Anthropic's infrastructure over the internet, so a `localhost` address isn't reachable from there. To use this server on those surfaces, you host it at a public HTTPS URL and people add that URL as a connector.

Once the server has a public URL, these pages cover each step:

* [Add a connector by URL](/docs/connectors/custom/add-unlisted#add-a-connector-by-url): add the server to your own Claude account as a custom connector
* [Test in Claude as a custom connector](/docs/connectors/building/testing#test-in-claude-as-a-custom-connector): check the connection, the tool list, and a real call from a chat, including how to expose a server that's still on your machine through a tunnel
* [Authentication for connectors](/docs/connectors/building/authentication): add sign-in before real users connect, because this quickstart server lets anyone who can reach it call its tools
* [Publish to the directory](/docs/directory/publish): submit the server for review so people can find it in Claude

## Clean up

When you're done, stop the server by pressing `Ctrl+C` in the first terminal. Then, from the `mcp-quickstart` folder, remove the entry from Claude Code:

```bash theme={null}
claude mcp remove quickstart
```

Claude Code confirms with `Removed MCP server "quickstart" from local config`.

## Next steps

* [Add an interactive UI to your MCP server](/docs/connectors/building/mcp-apps/quickstart): give `roll_dice` a small UI that shows the dice inside the conversation
* [Build an MCP server for Claude](/docs/connectors/building/index): plan a real server around what Claude's client supports, including authentication, result size limits, and timeouts
* [Test your connector](/docs/connectors/building/testing): add your hosted server to Claude as a custom connector and debug connection failures
* [Build your first plugin](/docs/plugins/quickstart): bundle your connector with a skill that teaches Claude when to use it, and submit both to the directory