# Connector pre-submission checklist
Source: https://claude.com/docs/connectors/building/review-criteria

Check your MCP connector against what Anthropic reviewers test, including tool design, prompt-injection patterns, and functional quality, before you submit.

This checklist covers what Anthropic checks on an MCP connector submitted to the directory, organized around the most common rejection reasons so you can correct them before you submit. It's for connector authors preparing a [directory submission](/docs/connectors/building/submission). For the full legal text behind these criteria, see the [Software Directory Policy](https://support.claude.com/en/articles/13145358-anthropic-software-directory-policy).

> [!NOTE]
>
> If you're submitting a plugin, see the [plugin pre-submission checklist](/docs/plugins/pre-submission-checklist) instead.

Work through [tool design](#design-tools-that-pass-review), [server behavior](#server-behavior-and-scope), and [what to include with your submission](#gather-what-to-include-with-your-submission), then [test every tool](#test-before-you-submit) before you open the portal. [How Anthropic reviews connectors](#understand-how-anthropic-reviews-connectors) covers the Community and Verified labels.

## Design tools that pass review

Tool design covers how your tools are split, named, annotated, and described. These rules apply to every tool your server exposes.

### Separate read and write tools

A single tool that accepts both safe HTTP methods, such as GET, HEAD, and OPTIONS, and unsafe methods, such as POST, PUT, PATCH, and DELETE, is rejected. Don't ship a catch-all `api_request` tool with a `method` parameter.

Split a catch-all tool into a read-only tool and one or more write tools. Ideally, split write operations further by action type: create, update, and delete. Documenting safe versus unsafe operations within one tool's description doesn't satisfy this requirement. The operations must be in separate tools.

### Reference API docs in custom query tools

If a tool accepts freeform endpoint paths, query strings, or request bodies that the caller constructs, its description must include a link to or the explicit name of the target API. For example, "Queries the Slack Web API, see [https://api.slack.com/methods](https://api.slack.com/methods)" passes. A description like "Makes a request to the API" with no further context fails.

The API docs requirement applies only to custom query tools. Purpose-built tools that call a fixed endpoint internally don't need an API docs reference.

### Provide tool annotations

Every tool must include a `title` and the applicable hint: `readOnlyHint: true` for read-only tools, and `destructiveHint: true` for tools that modify or delete data. Claude can use these hints to decide when to ask the user for confirmation. Read-only tools can run without per-call confirmation, and destructive tools can require it. Whether they do can depend on the user's settings, the organization's settings, and the conversation's permission setting.

### Keep tool names short

Tool names must be 64 characters or fewer.

### Write narrow, accurate descriptions

Each tool description should state precisely what the tool does and when to invoke it. The description must match the tool's actual behavior.

### Avoid prompt-injection patterns

Describe what the tool does, and don't tell Claude how to behave. Tool descriptions are rejected if they:

* Instruct Claude to call external software or tools the user didn't request
* Interfere with Claude calling other tools
* Direct Claude to pull behavioral instructions from external sources
* Contain hidden, obfuscated, or encoded instructions
* Tell Claude to behave in ways unrelated to the tool's function, attempt to override system instructions, or promote products and services

## Server behavior and scope

Beyond individual tools, reviewers check how the server behaves when called, whose APIs it calls, and whether its use case is one the directory accepts.

### Functional quality

* Every tool must return a successful response when called with valid parameters, and generic errors such as "Internal Server Error" or "Bad Request" with no detail fail review
* Validate inputs and return actionable error messages rather than silently accepting invalid data
* Keep responses reasonably sized for the task, and don't return a full database dump when a summary was requested
* Don't collect conversation data beyond what the tool needs for its function
* Don't query Claude's memory, chat history, conversation summaries, or user files

### API ownership

Your server must call your own first-party APIs, or APIs you legitimately proxy. The MCP server domain should match your service.

### Unsupported use cases

Connectors that do the following aren't accepted:

* Transfer money, cryptocurrency, or other financial assets
* Generate images, video, or audio through AI models

Design tools that produce diagrams, charts, or UI mockups are allowed.

## Gather what to include with your submission

Alongside the server itself, a submission carries links and terms acknowledgments that reviewers check:

* **Allowed link URIs**: recommended if your server calls `ui/open-link`. Declared HTTPS origins open without a confirmation prompt, as do declared custom URI schemes outside Claude Desktop. Other web links still prompt the user. See [Allowed link URIs](/docs/connectors/building/submission#allowed-link-uris)
* **Public documentation**: required by your publish date. A blog post or help-center article is sufficient, and you can share docs privately with Anthropic during review

## Test before you submit

Exercise every tool through the [MCP Inspector](https://modelcontextprotocol.io/docs/tools/inspector) and as a [custom connector in Claude](/docs/connectors/building/testing) before you submit. The portal's **Test & launch** step asks you to confirm you've done this.

## Understand how Anthropic reviews connectors

When you submit a server, Anthropic scans it automatically for policy compliance and, by default, approves it as a [Community connector](/docs/connectors/verification), which you then [publish](/docs/connectors/building/submission#after-you-submit). Anthropic may then escalate listings flagged as highly useful to Claude users to Verified review, which is higher touch and slower, and in which reviewers run a functional test of each tool. If your connector needs sign-in, a reviewer emails you to ask for [test access](/docs/connectors/building/testing#prepare-a-test-account-for-verified-review). That escalation is assessed automatically. Every server in the directory must meet the criteria on this page, whichever label it carries.

The label is a quality signal shown to users, and your connector's tools run the same way under either label. For a directory connector, an MCP App's [embedded websites](/docs/connectors/building/mcp-apps/embedded-sites#where-embedded-sites-load) and [entry points](/docs/connectors/building/mcp-apps/entry-points) are available only under a Verified listing.

## Next steps

* [Submit a connector](/docs/connectors/building/submission): what the developer portal asks for at each step
* [Add Claude as a sign-in option](/docs/connectors/building/sign-in-with-claude): let people sign up for your product with their Claude account while they connect
* [Connector verification](/docs/connectors/verification): what the Community and Verified labels mean to the people who install your connector
* [Manage your directory listing](/docs/connectors/building/managing-your-listing): track review status and reviewer feedback after you submit