# Add Claude as a sign-in option for your connector
Source: https://claude.com/docs/connectors/building/sign-in-with-claude

Let new users sign up for your application with their Claude account while they add your MCP connector in Claude.

Add Claude as a sign-in option so that Claude users can become your users. When they add your connector, they can create an account or link an existing one with their Claude account, and use it to sign back in later.

This page is for developers whose remote connector has a [Verified listing](/docs/connectors/verification#list-your-own-connector) in the directory. The sign-in option is in beta. You set it up with an [OAuth app in the Claude Console](https://platform.claude.com/docs/en/manage-claude/oauth-apps/sign-in-with-claude).

> [!NOTE]
>
> These cases are covered on other pages:
>
> * **Listing your connector first**: see [Submit a connector](/docs/connectors/building/submission)
> * **Adding the sign-in option only to your app or website**: see [Let people sign in with Claude](https://platform.claude.com/docs/en/manage-claude/oauth-apps/sign-in-with-claude)
> * **Connecting an organization's users automatically**: see [Enterprise Managed Auth](/docs/connectors/building/enterprise-managed-auth)

To start building, go to [Requirements for signing in with Claude](#requirements-for-signing-in-with-claude).

## Why add Claude as a sign-in option

Signing up and connecting happen in one flow that ends back in Claude, which helps you do the following:

* **Acquire new users**: Claude users become your users by signing up from inside Claude
* **Reduce drop-off at sign-up**: new users sign up with their Claude account instead of creating a separate login
* **Reach Claude users where they already work**: people find and add connectors from inside Claude, such as from the directory or a suggestion in a chat
* **Offer one login everywhere**: the same option works in your app or website

## What people see during sign-in

On the [plans and apps that offer the option](#where-claude-offers-the-sign-in-option), a person who adds your connector first sees a dialog box that asks **How do you want to sign in?**

![Dialog box in Claude titled Connect Example that asks How do you want to sign in? The first option is Continue with Claude, with the line Sign up or sign back in as user@example.com. The second option is Use a different login, with the line Another email, Google, or work sign-in.](https://mintcdn.com/claude-ai/-Fz32rmn65gVTKk1/images/connectors/sign-in-with-claude-dialog.png?fit=max\&auto=format\&n=-Fz32rmn65gVTKk1\&q=85\&s=14c09134c7373a4e401cfbad32b21b97)

**Use a different login** opens your usual login page. A new user who selects **Continue with Claude** goes through these pages:

1. Claude's approval page, which shows your OAuth app's name and the details that the app asks for
2. Your sign-up steps, including your [privacy policy and terms](#requirements-for-signing-in-with-claude)
3. Your permission screen, where the person allows Claude to access their account with you

The person then returns to Claude with your connector connected. If you want people to see your site first, you can [show your own page](#add-the-claude-buttons) before Claude's approval page.

### Where Claude offers the sign-in option

Claude shows the **How do you want to sign in?** dialog box on claude.ai, including in a phone's browser, and in Claude Desktop. It appears when a person adds your connector from places such as these:

* Your listing in the [Connectors Directory](/docs/connectors/directory)
* A [connector suggestion](/docs/connectors/building/directory-vs-custom#suggested-connectors) in a chat, in Cowork, or on the **Code** tab
* A plugin that includes your listing's server address

Claude shows the dialog box on some plans and apps:

* **Free, Pro, Max, and Ultra plans**: the dialog box appears when the person adds your connector, and again when they retry an unfinished first sign-in
* **Team plan**: the dialog box appears when a member first connects your connector, and again when they retry an unfinished first sign-in. It doesn't appear when an Owner adds the connector for the organization
* **Enterprise plan**: the dialog box appears only on your connector's [test page](https://platform.claude.com/docs/en/manage-claude/oauth-apps/sign-in-from-your-connector-test#test-your-connector). To reach Enterprise organizations, support [auto-connect](/docs/connectors/building/enterprise-managed-auth) too
* **Claude mobile apps**: the dialog box doesn't appear, on any plan

Without the dialog box, people connect through your login page as usual. See [more cases with no dialog box](https://platform.claude.com/docs/en/manage-claude/oauth-apps/sign-in-from-your-connector-test#when-claude-doesnt-send-the-parameter).

## How signing in with Claude works

Signing in with Claude uses OpenID Connect (OIDC). Anthropic is the OpenID provider, and your authorization server is the client. The sign-in runs inside the [OAuth flow that connects Claude to your server](/docs/connectors/building/authentication), so there are two requests:

* **Claude's request** goes to your authorization server and asks for access to the person's account. If the person selects **Continue with Claude** in [Claude's dialog box](#what-people-see-during-sign-in), the request has one more parameter, `idp_hint=claude`
* **Your sign-in request** goes to `auth.claude.com` and asks who the person is. It's an authorization code flow with PKCE that ends with a signed ID token

With the ID token, your authorization server finds or creates the person's account. After the person allows access, it completes Claude's request as usual. For the full flow, see [Let people sign up from your connector](https://platform.claude.com/docs/en/manage-claude/oauth-apps/sign-in-from-your-connector) and [How to sign users in](https://platform.claude.com/docs/en/manage-claude/oauth-apps/sign-in-with-claude-flow) in the Claude Platform docs.

![Sequence diagram with three participants: Claude, your authorization server, and auth.claude.com. 1, Claude sends its authorization request to your authorization server with idp_hint=claude. 2, your authorization server can show a Continue with Claude page, which is optional. 3, it sends its own sign-in request to auth.claude.com. 4, the person approves the request there. 5, your authorization server exchanges the returned code for an ID token. 6, it finds or creates the account and shows your permission screen. 7, it returns your authorization code to Claude. Steps 3 to 5 are the OpenID Connect sign-in, which runs inside the request from Claude. Requests are solid arrows and responses are dashed arrows.](https://mintcdn.com/claude-ai/-Fz32rmn65gVTKk1/images/connectors/sign-in-with-claude-flow.svg?fit=max\&auto=format\&n=-Fz32rmn65gVTKk1\&q=85\&s=00f0c8ba97968d60986a0acbc0bb5e25)

### What your product receives from Claude

The ID token from `auth.claude.com` holds the details that the person approved:

* **User identifier**: the `sub` claim, which stays the same each time the person signs in through your OAuth app. Use it to find their account
* **Email address**: sent when you request the `email` scope. Use it with the [`email_verified` claim](https://platform.claude.com/docs/en/manage-claude/oauth-apps/sign-in-with-claude-scopes-tokens-and-claims#email-verified) to [match an existing account](https://platform.claude.com/docs/en/manage-claude/oauth-apps/sign-in-with-claude-flow#map-the-user-to-your-own-account-data-model)
* **Name**: sent when you request the `profile` scope, if the account has a name

Your product never receives the credentials that the person uses to sign in to Claude. Approving a sign-in that asks only for these details doesn't let your OAuth app use Claude on the person's behalf or bill them. For the full reference, see [Sign-in scopes, tokens, and claims](https://platform.claude.com/docs/en/manage-claude/oauth-apps/sign-in-with-claude-scopes-tokens-and-claims).

## Requirements for signing in with Claude

The Claude Platform docs have the full lists of [requirements for your connector](https://platform.claude.com/docs/en/manage-claude/oauth-apps/sign-in-from-your-connector#before-you-begin) and [requirements for your OAuth app](https://platform.claude.com/docs/en/manage-claude/oauth-apps/sign-in-with-claude-setup#prerequisites). To offer the sign-in option, you need each of these:

* **A published, Verified listing**: the connector is remote and has one server address, and its [**Authentication requirement**](/docs/connectors/building/authentication#enter-your-oauth-client-in-the-developer-portal) is **Always required**. It shows no form in Claude before it connects, such as a region picker. [Anthropic decides which listings are Verified](/docs/connectors/verification#list-your-own-connector)
* **A Claude Platform account**: a [Claude Console](https://platform.claude.com) organization on the Claude API, where you have the Admin role. If you use Claude only through a cloud platform, [create a separate organization](https://platform.claude.com/docs/en/manage-claude/oauth-apps/sign-in-with-claude-setup#prerequisites)
* **An OAuth app**: you create it in that organization. Your server authenticates as the app with a client secret or a signed JWT. Use one app for your product and your connector. Each app gives a person a different identifier (`sub`), so two apps can lead to two accounts
* **One Claude account that manages both the app and the listing**: your connector appears in the app's settings only for an Admin of the Console organization who also manages the listing on claude.ai. On a Team or Enterprise plan, use an Owner or Primary Owner
* **Control of your authorization server**: you can change its authorization endpoint, login page, and permission screen, even if a vendor hosts them
* **A privacy policy and terms**: under Section 2 of the [Linked Identity Terms](https://www.anthropic.com/legal/linked-identity-terms), you must present both to the person before creating an account for them. The section also says when you must delete Sign-In Data, such as name and email address

To build and publish, you also need items such as a test server and a domain of your own.

> [!NOTE]
>
> Signing in with Claude is a Beta Service: prerelease software provided under your agreement with Anthropic, such as the [Commercial Terms of Service](https://www.anthropic.com/legal/commercial-terms), and the [Service Specific Terms](https://www.anthropic.com/legal/service-specific-terms). Endpoints, parameters, and behavior can change during the beta. It might not be suitable for production use.

## Set up signing in with Claude

These steps are a summary. For the full instructions, see [Set up and publish your sign-in app](https://platform.claude.com/docs/en/manage-claude/oauth-apps/sign-in-with-claude-setup) and [Test and turn on sign-up from your connector](https://platform.claude.com/docs/en/manage-claude/oauth-apps/sign-in-from-your-connector-test) in the Claude Platform docs.

Anthropic reviews both your OAuth app and the sign-in option. These steps submit the option after the app is live. If the Claude Console offers it, you can [submit both together](https://platform.claude.com/docs/en/manage-claude/oauth-apps/sign-in-from-your-connector-test#include-connectors).

**1. Create the OAuth app**

In the Claude Console, go to [**OAuth apps**](https://platform.claude.com/customers/oauth-apps) and [create a sign-in app](https://platform.claude.com/docs/en/manage-claude/oauth-apps/sign-in-with-claude-setup), or open the one that your product already uses. Then [set it up for your connector](https://platform.claude.com/docs/en/manage-claude/oauth-apps/sign-in-from-your-connector#set-up-your-oauth-app). A new app starts in testing, where only its test users can sign in.

**2. Write the sign-in code**

On your authorization server, [add a Claude button](#add-the-claude-buttons) and [handle Claude's request](https://platform.claude.com/docs/en/manage-claude/oauth-apps/sign-in-from-your-connector#handle-claudes-request). Then [try the flow on a test server](https://platform.claude.com/docs/en/manage-claude/oauth-apps/sign-in-from-your-connector#test-on-your-test-server).

**3. Test your connector**

Deploy your changes to the authorization server that your listing uses. While the app is in testing, show the login page's button only to your test users. In the Claude Console, open the app from **OAuth apps**. On its **Settings** tab, find your connector under **Connectors** and click **Test sign-in** to [test with the **How do you want to sign in?** dialog box](https://platform.claude.com/docs/en/manage-claude/oauth-apps/sign-in-from-your-connector-test#test-your-connector).

**4. Publish the app for review**

If you haven't yet, [publish the app](https://platform.claude.com/docs/en/manage-claude/oauth-apps/sign-in-with-claude-setup#publish-the-app) so that any Claude user can sign in. Continue when its status is **Active**.

**5. Submit the sign-in option for review**

Show the login page's button to everyone, and switch to your organization's default workspace in the Claude Console. Open the app from **OAuth apps**. On its **Settings** tab, under **Connectors**, click **Submit for review** and select the connectors whose servers use this app. [Check the connector's status](https://platform.claude.com/docs/en/manage-claude/oauth-apps/sign-in-from-your-connector-test#turn-on-the-dialog-box) there. After it reads **Live**, the **How do you want to sign in?** dialog box reaches your users within about 2 hours.

## Add the Claude buttons

Your authorization server can show a Claude button in two places:

* **Your login page (required)**: add a Claude button next to your other options. People who signed up with Claude have no password with you, so they need this button when they come back
* **A page for requests with `idp_hint=claude` (optional)**: Claude [sends this parameter](#how-signing-in-with-claude-works) when a person chooses to sign in with Claude. You can redirect them straight to Claude's approval page. If you want them to see your site first, show a page with one Claude button and your product's name

Either button can use any of these phrases:

* Sign in with Claude
* Sign up with Claude
* Continue with Claude
* Log in with Claude
* Link your Claude account
* Link your Claude identity

![The Continue with Claude and Sign in with Claude buttons, each in a light and a dark version, with the Claude logo before the words.](https://mintcdn.com/claude-ai/-Fz32rmn65gVTKk1/images/connectors/sign-in-with-claude-buttons.svg?fit=max\&auto=format\&n=-Fz32rmn65gVTKk1\&q=85\&s=ab19fa9fe3296ac8533a1ccf3ab4f6d6)

Use the light or the dark button. Copy its HTML and CSS from [Claude buttons](https://platform.claude.com/docs/en/manage-claude/oauth-apps/buttons#sign-in-with-claude), which also has the colors and the logo file.

## Next steps

* [Let people sign up from your connector](https://platform.claude.com/docs/en/manage-claude/oauth-apps/sign-in-from-your-connector): build the flow on your authorization server
* [Set up and publish your sign-in app](https://platform.claude.com/docs/en/manage-claude/oauth-apps/sign-in-with-claude-setup): create, test, and publish the OAuth app
* [How to sign users in](https://platform.claude.com/docs/en/manage-claude/oauth-apps/sign-in-with-claude-flow): see code samples for each sign-in step