# Serve skills from your MCP server
Source: https://claude.com/docs/connectors/building/skills

Serve skills from your MCP server to Claude with the Skills extension: capabilities, skill entries, frontmatter rules, limits, scanning, and testing.

Skills over MCP lets your MCP server give Claude [skills](/docs/skills/overview). It uses the MCP [Skills extension](https://modelcontextprotocol.io/extensions/skills/overview).

This page is for MCP server developers. Start with [Declare the Skills extension](#declare-the-skills-extension).

> [!NOTE]
>
> To use a server's skills, see [Use skills from MCP servers](https://code.claude.com/docs/en/mcp#use-skills-from-mcp-servers).

## Where your skills load

Your skills load in these apps:

* **Claude Code**: in the [supported setups](https://code.claude.com/docs/en/mcp#requirements-for-skills-from-mcp-servers). Skills from a connector added on claude.ai require v2.1.347 or later. Skills from other servers require v2.1.331 or later.
* **Chats in Claude**: from [connectors](/docs/connectors/getting-started), on the web and in the desktop and mobile apps, on Pro, Max, Ultra, Team, and Enterprise plans

These chats don't load skills:

* Chats outside the [unified Claude experience](https://support.claude.com/en/articles/16761823-claude-cowork-and-chat-are-one-claude), which combines chat and Cowork. If the message box offers a choice of **Chat** or **Cowork**, the account doesn't have it.
* Chats without a [supported model](https://code.claude.com/docs/en/mcp#where-mcp-skills-are-supported), and most chats with **Auto** selected in the model picker
* Chats in an organization with a compliance setting such as HIPAA

For members who sign in on a Team or Enterprise plan, the organization must [turn skills on](https://code.claude.com/docs/en/mcp#turn-on-skills-for-an-organization) before Claude can load them. Anthropic keeps skills off for some connectors. Claude can [ask the user](https://code.claude.com/docs/en/mcp#approvals-for-mcp-skills) before it loads a skill.

Chats and [Claude Code setups](https://code.claude.com/docs/en/mcp#where-mcp-skills-are-supported) that can't load skills can still get your tool list. If a tool does the same job as a skill, keep the tool in `tools/list`. Accept calls to it even when a request declares the extension.

## Declare the Skills extension

Serve [MCP revision 2026-07-28](https://modelcontextprotocol.io/specification/2026-07-28) over Streamable HTTP, or over stdio for Claude Code. Keep answering `initialize` for the earlier revisions that you already serve. Add these members to your `server/discover` response. The example leaves out the response's other members:

```json theme={null}
{
  "supportedVersions": ["2026-07-28"],
  "capabilities": {
    "resources": {},
    "extensions": { "io.modelcontextprotocol/skills": {} }
  }
}
```

The TypeScript SDK (`@modelcontextprotocol/server` 2.5.0) can serve skills for you. It declares the extension, computes the digests, and answers `skills/list`, `skills/get`, and `resources/read`. To set it up, follow the [SDK's skills guide](https://ts.sdk.modelcontextprotocol.io/v2/servers/skills).

Serve with `createMcpHandler` or `serveStdio`. If you call `server.connect()` with a Streamable HTTP or stdio transport, your server refuses `server/discover`, and Claude lists no skills.

The Python SDK (`mcp` 2.3.0) has no skills helper, so add the methods with its `Extension` class.

Include `resultType: "complete"`, an integer `ttlMs`, and `cacheScope` (`"public"` or `"private"`) in these results:

* **`skills/list`**: return one entry per skill in `skills`
* **`skills/get`**: return the current entry for `params.uri` in `skill`. For a connector, each load needs this call.
* **`resources/read`**: return one `contents` item with the requested `uri` and `text` or `blob`

Declare the extension and answer these methods even when a request's client capabilities don't name it. Claude Code v2.1.332 or later names it on `skills/list` and `skills/get`.

Claude Code also calls `resources/list`, where an empty list is enough.

## List your skills

Each `skills/list` entry describes one skill:

```json theme={null}
{
  "uri": "skill://pdf/SKILL.md",
  "frontmatter": { "name": "pdf", "description": "Fill PDF forms" },
  "resources": [
    {
      "uri": "skill://pdf/SKILL.md",
      "digest": "sha256:ee6024f82b2b67a88a67e49b6a8e90d82ce5084f5e5df5cb26c7a3c6d392b3ae",
      "size": 89
    }
  ]
}
```

Follow these rules for each entry:

* **`uri`**: the address of `SKILL.md`. Claude compares exact strings.
* **`frontmatter.name`**: 1 to 64 lowercase letters, digits, and single inner hyphens, matching the last folder in `uri`. Don't use `anthropic-skills`. The name is reserved, and Claude can hide all your skills if one has it.
* **`resources`**: each file in the skill's folder once, including `SKILL.md`, with a `uri` such as `skill://pdf/templates/form.md`. Don't send `"dynamic"`.
* **`digest` and `size`**: `sha256:` with 64 lowercase hex digits, and the byte count

Claude uses a loaded skill's file only if you listed it and its bytes match. In `SKILL.md`, name other files with plain relative paths, such as `templates/form.md`.

### Write the frontmatter

The entry's `frontmatter` must have the same fields and values as `SKILL.md`. In that file, follow these rules:

* **Types**: quote text that YAML can retype, such as `"yes"`, `"12:30"`, or `"0755"`
* **Characters**: leave out YAML anchors, and keep `---` out of values. Put a space after `&`, unless it's inside a word such as `R&D`.
* **Ignored fields**: Claude ignores fields such as `allowed-tools`, `hooks`, and `model`. Keep them in the entry anyway.

## Limits on skills

Stay within these limits:

* **List**: 100 skills and 512 KiB per server
* **Skill**: 512 files and 16 MiB
* **`SKILL.md`**: 1 MB, with 32 KiB of frontmatter as JSON

### Limits on scanned skills

Anthropic [scans skills](https://code.claude.com/docs/en/mcp#safety-of-mcp-skills) from [directory](/docs/connectors/directory) connectors, and from custom connectors in Enterprise organizations that have security scanning turned on. When you change, add, or remove a file, the skill gets a new version. When Claude tries to load that version, the scan starts and fetches the listed files from your server. Claude can't load the version until the scan finishes, and the scan can block it. A scan can take several minutes.

Keep scanned skills within these limits:

* **Time**: return all the listed files in less than 55 seconds in total
* **Files**: leave out archives, compiled or minified code, and system files such as `.DS_Store`
* **Paths**: 400 bytes and 10 segments, including the skill's folder. Use letters, digits, `.`, `-`, and `_`.

## Test your skills

For a server that you add directly, such as with `claude mcp add`, Claude Code skips the [32 KiB frontmatter limit](#limits-on-skills) and the [limits on scanned skills](#limits-on-scanned-skills). Claude also skips the limits on scanned skills for a custom connector, unless your Enterprise organization has security scanning turned on. Check both sets of limits yourself.

After a connector starts to serve revision 2026-07-28, its skills can take a day to show. A changed list can take hours to show in chats.

**1. Add your server**

In your terminal, run these commands with your server's URL:

```bash theme={null}
claude mcp add --transport http docs https://mcp.example.com/mcp
claude --debug=mcp
```

**2. Check the list**

At the Claude Code prompt, enter `/mcp`, select **docs**, and look for **Protocol** 2026-07-28 and **View skills**. The [debug log](https://code.claude.com/docs/en/debug-your-config#check-mcp-servers) names dropped entries.

**3. Load a skill**

At the Claude Code prompt, enter `/docs:<skill>`. A failed check names the size, checksum (`digest`), or header (frontmatter). After a fix or an edit, restart your server. Then enter `/mcp`, select **docs**, and select **Reconnect**.

**4. Test as a connector**

[Add a custom connector](/docs/connectors/building/testing#test-in-claude-as-a-custom-connector), start a new [chat that loads skills](#where-your-skills-load), and ask Claude to use the skill. Allow the skill if Claude asks. Your server receives `skills/get`.

## Next steps

* [Troubleshoot MCP skills](https://code.claude.com/docs/en/mcp#troubleshoot-mcp-skills): find the cause when your skills don't show or don't load
* [Create custom skills](/docs/skills/how-to): write the `SKILL.md` file and its resources