# Submit a connector to the directory
Source: https://claude.com/docs/connectors/building/submission

Submit a remote MCP server or MCP App to the Connectors Directory through the developer portal: requirements, screenshot specs, and what each step asks for.

You submit a remote MCP server to the [Connectors Directory](/docs/connectors/directory) through the developer portal at [claude.ai/directory/manage](https://claude.ai/directory/manage), where you choose **MCP connector**.

This page is for connector authors who are ready to submit. It starts with a [checklist](#pre-submission-checklist-for-connectors), then covers [where to submit your connector](#choose-where-to-submit-your-connector), the [requirements every submission must meet](#meet-the-submission-requirements), and [what to have ready for each step of the portal](#submit-through-the-developer-portal). [Connector review criteria](/docs/connectors/building/review-criteria) explains what reviewers look for in your tools and server, so read it alongside the checklist.

> [!NOTE]
>
> If you're submitting a plugin rather than a connector, see [Submit a plugin](/docs/plugins/submit) instead.

## Pre-submission checklist for connectors

Work through this list before you open the portal. Each item links to where it is explained, and the rest of this page covers the requirements and the portal steps in detail.

* **Your server is remote and reachable over HTTPS**: the portal asks for an `https://` URL. A local server can't be submitted on its own; include it in a [plugin](/docs/plugins/submit) instead
* **Authentication works for Claude's client**: OAuth 2.0 if your tools act on a user's account, or no authentication for public data, as [Authentication for connectors](/docs/connectors/building/authentication) describes. You don't need Verified status or any separate approval for authentication to work
* **Every tool has a `title` and a `readOnlyHint` or `destructiveHint` annotation**: the portal flags tools that are missing them, and [review criteria](/docs/connectors/building/review-criteria#design-tools-that-pass-review) explain how reviewers read tool names and descriptions
* **You've tested it in Claude**: add the server as a [custom connector](/docs/connectors/building/testing#test-in-claude-as-a-custom-connector) and call each tool from a conversation; the portal's **Test & launch** step asks you to confirm this
* **You have the listing materials**: documentation URL, privacy policy URL, support contact, an icon, and for an [MCP App](/docs/connectors/building/mcp-apps/getting-started) the [carousel screenshots](#carousel-screenshots-for-mcp-apps)
* **Your account can submit**: any paid Claude plan. See [who can submit](/docs/directory/publish#confirm-you-can-submit-to-the-directory)
* **If a plugin of yours points at this server, submit the server anyway**: the connector listing gives your organization the server's details, authentication configuration, and dashboard, and lets you pair it with the plugin. See [Submit your plugin, and your MCP server as a connector](/docs/directory/publish#submit-your-plugin-and-your-mcp-server-as-a-connector)

Then open the [developer portal](https://claude.ai/directory/manage), select **Submit new**, and choose **MCP connector**.

## Choose where to submit your connector

A connector submission is an MCP server, and where you submit it depends on whether the server is remote or local:

* **Remote MCP servers**: internet-hosted servers that provide tools and data to Claude. Submit them through the [developer portal](https://claude.ai/directory/manage) and choose **MCP connector**
* **MCP Apps**: remote MCP servers that [surface interactive UI](/docs/connectors/building/mcp-apps/getting-started). Submit them through the portal as remote servers, and include [carousel screenshots](#carousel-screenshots-for-mcp-apps) for the directory listing
* **Local MCP servers**: desktop extension listings in the directory are deprecated, and the directory no longer accepts local servers packaged as [MCP Bundles (MCPB)](/docs/connectors/building/mcpb). To distribute a local server through the directory, include it in a [plugin](/docs/plugins/submit)

Skills aren't a standalone submission type. Bundle them in a [plugin](/docs/plugins/submit).

Anyone on a paid Claude plan can submit through the portal. [Who can submit to the directory](/docs/directory/publish#confirm-you-can-submit-to-the-directory) has the plan, role, and organization requirements, which are the same for connectors and plugins.

## Meet the submission requirements

Every connector in the directory must comply with the directory terms and meet a fixed set of security, annotation, authentication, privacy, and documentation requirements. MCP Apps add screenshot requirements, and connectors that open external links can add an allowlist.

### Directory terms

All servers in the directory must comply with:

* [Anthropic Software Directory Terms](https://support.claude.com/en/articles/13145338-anthropic-software-directory-terms)
* [Anthropic Software Directory Policy](https://support.claude.com/en/articles/13145358-anthropic-software-directory-policy)

By submitting a connector, you also agree to:

* Maintain your connector's security and functionality
* Respond to security issues promptly
* Provide accurate descriptions and documentation

### Requirements for every connector

All MCP connectors submitted to the directory must meet these requirements:

* **Security**: meet Anthropic's security standards
* **Tool annotations**: every tool includes a `title` and the applicable `readOnlyHint` or `destructiveHint`
* **Authentication**: use OAuth 2.0 for authenticated services
* **Privacy policy**: local connectors must include privacy policies
* **Documentation**: provide clear setup and usage instructions

If your connector opens external links, also provide your [allowed link URIs](#allowed-link-uris) so users aren't prompted to confirm each one.

### Privacy policy for local connectors

Local connectors must include:

* A "Privacy Policy" section in `README.md`
* A `privacy_policies` array in `manifest.json`, for `manifest_version` 0.2 and later
* HTTPS URLs to privacy policies

The privacy policy must cover:

* Data collection practices
* Usage and storage
* Third-party sharing
* Data retention
* Contact information

> [!WARNING]
>
> Missing or incomplete privacy policies result in immediate rejection.

### Allowed link URIs

If your connector uses the `ui/open-link` capability to open URLs in the user's browser or native apps, provide the list of link targets your server will request. Claude uses this list to suppress the **Open external link** confirmation prompt for destinations you've declared. Links to any other web destination still work, but users are asked to confirm before the link opens.

The allowed link URIs list is optional. If you omit it, users see a confirmation prompt each time your connector opens a web link.

Provide each entry in one of these forms:

* **HTTPS origin**: `https://example.com`. Only the scheme and hostname are matched, and paths, ports, and query strings are ignored. Subdomains aren't implied, so list each one, such as `https://app.example.com` and `https://docs.example.com`
* **Custom URI scheme**: `myapp:` for deep links into a native app you own. Only the scheme is matched. Claude Desktop doesn't open these links

Every origin and scheme you list must be owned by you, the submitting organization. You may not list third-party domains or URI schemes registered to apps you don't publish. Entries you don't own are removed during review. [Open external links from MCP Apps](/docs/connectors/building/mcp-apps/external-links) explains how Claude matches entries and when the prompt still appears.

### Carousel screenshots for MCP Apps

An MCP App submission includes screenshots for its directory listing carousel. Prepare them to these specifications:

* **Format**: PNG
* **Width**: at least 1000px
* **Count**: 3–5 images
* **Crop**: to the app response only, without the prompt in the image
* **Aspect ratio**: any
* **Paired prompts**: provide the prompt text separately for each screenshot
* **Mobile**: no separate mobile assets are required, and one batch covers all surfaces
* **Video or GIF**: not accepted

A carousel template is available in the [Anthropic MCP Apps Figma community file](https://www.figma.com/community/file/1597641111449594397/mcp-apps-for-claude).

### Detail card description

You write the detail card description in the submission portal, and Anthropic can't edit it. The disclaimer text shown on connector cards is general and not customizable per partner.

## Submit through the developer portal

The developer portal at [claude.ai/directory/manage](https://claude.ai/directory/manage) takes your submission in a series of steps. Before you open it, have these ready:

* Your documentation URL and privacy policy URL
* Your connector's icon
* Carousel screenshots, if you're submitting an MCP App, per the [screenshot specifications](#carousel-screenshots-for-mcp-apps)

Your progress saves automatically in your browser as you move between steps, so within a browser session you can return to earlier steps without losing work. Each step asks for the following:

**1. Connection**

Connect the server you're submitting, by pasting its `https://` URL or choosing a custom connector you've already added to Claude. If your users connect to different URLs, select **Users connect to different URLs** and choose **Multiple URLs** or **URL pattern**. A listing that uses one of these options can be published only once it has the **Verified** label, as [Servers with per-customer URLs](/docs/connectors/building/authentication#servers-with-per-customer-urls) explains.

**2. Tools**

Your server's tools, prompts, and resources sync automatically from the connected server, grouped by whether their annotations declare them read-only or write. If any tools are flagged for missing titles or annotations, fix them on your server before submitting.

**3. Listing**

The public-facing listing: server name up to 100 characters, one-liner up to 200 characters, description up to 2,000 characters, one to five categories, documentation URL, privacy policy URL, support contact, icon, and the URL slug for your listing page. The slug is permanent once published.

**4. Use cases**

The primary use cases, what users need before they can connect, such as accounts, plans, or other setup, and whether the connector reads data, writes data, or both.

**5. Company**

Company name and website, plus a primary contact for review updates.

**6. Authentication**

In the **How users authenticate** section, choose whether users must sign in under **Authentication requirement**, and how they sign in under **Authentication methods**. Choose **Required when the server asks** if your server starts without sign-in and only some tools need it. To have Anthropic hold your OAuth client, enter its client ID and secret here, as [Enter your OAuth client in the developer portal](/docs/connectors/building/authentication#enter-your-oauth-client-in-the-developer-portal) describes. [Authentication for connectors](/docs/connectors/building/authentication) covers each option.

If you chose **URL pattern** in the Connection step, Anthropic-held client credentials can't be used. If you chose **Multiple URLs**, a custom connection can't be used.

**7. Data handling**

Whether the underlying API is your own, proxied from a partner with permission, or a third party's you don't control, and whether the connector handles personal health data or sponsored content.

**8. Test & launch**

Confirmation that you've run every tool yourself, either through MCP Inspector or as a custom connector in Claude. Don't put credentials in the portal. If your listing goes to [Verified review](/docs/connectors/building/testing#prepare-a-test-account-for-verified-review), a reviewer asks for test access by email.

**9. Compliance**

Seven policy acknowledgments covering the directory guidelines, first-party API usage, financial transactions, AI media generation, prompt injection, conversation data collection, and public documentation. All seven are required.

**10. Review and submit**

Everything you've entered, for a final check before you submit. Any quality warnings, such as very short answers, appear here and are shared with the review team alongside your submission.

## After you submit

Anthropic scans your submission automatically for policy compliance and, by default, approves it as a Community connector. To list an approved connector in the directory, select **Publish** on its page in the portal. If you don't see **Publish**, ask an organization Owner, or anyone with the **Directory** permission, to publish it. A listing that uses an option under **Users connect to different URLs** can be published only once it has the **Verified** label.

Some submissions also get a review from a person, and those review times vary with queue volume. The portal is always open for new submissions. Your submission's status and any reviewer feedback appear in the portal at [claude.ai/directory/manage](https://claude.ai/directory/manage), and [Track your directory submission](/docs/directory/submission-status#mcp-connector-statuses) explains what each status in the portal means. [Manage your directory listing](/docs/connectors/building/managing-your-listing) covers reviewer feedback, listing edits, and the server health and usage metrics you get after publication.

For escalations, email `mcp-review@anthropic.com`.

If a submission is stuck, [Contact Anthropic about a submission](/docs/directory/submission-status#contact-anthropic-about-a-submission) gives the channel for an MCP connector.

## Next steps

* [Manage your directory listing](/docs/connectors/building/managing-your-listing): track review status, respond to reviewer feedback, and edit your listing
* [After publishing](/docs/connectors/building/after-publishing): release updates to your server, and delist
* [Connector verification](/docs/connectors/verification#list-your-own-connector): see how a Community listing becomes Verified and what each label means to users