# Test your connector
Source: https://claude.com/docs/connectors/building/testing

Test your MCP server against Claude as a custom connector before you submit it to the directory, including a local server exposed through a tunnel.

You test an MCP server against the real Claude client by adding it to Claude as a custom connector. There is no separate staging environment, so you test in production. Custom connectors use the same runtime as directory connectors, with exceptions for MCP Apps, [file transfers](/docs/connectors/building/files), and [skill scanning](/docs/connectors/building/skills#limits-on-scanned-skills). Plan for a custom connector's views to [lose some device features](/docs/connectors/building/mcp-apps/embedded-sites#device-features-in-views-that-embed-sites), such as the camera, while you test. Apart from features that read your directory listing or that aren't available to every organization, what works as a custom connector will work after publication.

For example, where embedded sites are available for custom connectors, a [website embedded in an MCP App](/docs/connectors/building/mcp-apps/embedded-sites#test-embedded-sites-with-a-custom-connector) loads while you test only after you allow it. After publication, the website loads only if your listing is Verified and allows its origin. An MCP App's [entry point](/docs/connectors/building/mcp-apps/entry-points#conditions-for-showing-an-app-on-the-artifacts-page) that appears while you test stays hidden for people who install a Community listing. For a custom connector, Claude [doesn't transfer files](/docs/connectors/building/files#test-in-claude-code), so test file transfers with a connector added from your listing.

This page is for developers with a running server, whether it's deployed or still on your machine. It covers adding the server to Claude, validating it with MCP Inspector, detecting Claude as the client, and preparing a test account for Verified review. If a connection fails while you test, [Troubleshoot your connector](/docs/connectors/building/troubleshooting) walks through each error message.

## Test in Claude as a custom connector

To test your server the way users reach it, add it to Claude as a custom connector by its URL. On Team and Enterprise plans, an Owner adds the connector for the organization. If you can't add one yourself, ask an Owner. Go to the [Connectors directory](https://claude.ai/customize/connectors) to start. For the steps on each plan, see [Add a connector that isn't in the directory](/docs/connectors/custom/add-unlisted#add-a-connector-by-url).

Once the connector is added, check these:

* **The connection**: the connector is in the list of [your connectors](https://claude.ai/customize/connectors/yours). If it shows **Connect** or **Reconnect**, sign-in didn't finish, and [Debug connection failures](#debug-connection-failures) covers the usual causes
* **Your tools**: open the connector's page and look under **Tool permissions**. Every tool your server advertises should be listed with the name and description you gave it, because those are what Claude reads when it decides to call a tool
* **A real call**: in a chat, turn the connector on from **+ > Connectors**, ask for something that needs one of your tools, and approve the call when Claude asks. Confirm on your server that the request arrived with the arguments you expected, and in Claude that the result reads well. [Use the connector in a conversation](/docs/connectors/getting-started#use-the-connector-in-a-conversation) shows what the user sees at each point
* **An MCP App**: while your app is open, Claude can mark the connector **Unverified**, in the conversation, in the side panel, and in full screen. The mark means that Anthropic hasn't verified the connector, not that your server has a fault. People who install your connector from a directory listing don't see it

### Test a local server

Claude reaches your server from Anthropic's infrastructure, so a server running on your machine needs a public URL. Expose it with a tunnel such as [Cloudflare Tunnel](https://developers.cloudflare.com/cloudflare-one/connections/connect-networks/) or `ngrok`, then add the tunnel URL as a custom connector. This is the recommended pattern for iterating on MCP Apps as well.

If your server uses the TypeScript SDK's `createMcpExpressApp()`, as the [quickstart server](/docs/connectors/building/quickstart) does, its DNS rebinding protection accepts only `localhost`, `127.0.0.1`, and `[::1]` in the `Host` header. A request that arrives with the tunnel's hostname in that header gets `403` with `Invalid Host: <hostname>`, and the connection fails. While you test through the tunnel, pass the tunnel's hostname in `allowedHosts`, replacing `abc123.example.com` with your tunnel's hostname:

```js theme={null}
const app = createMcpExpressApp({ allowedHosts: ['localhost', '127.0.0.1', 'abc123.example.com'] });
```

> [!WARNING]
>
> A tunnel exposes your local server to the public internet. Keep authentication enabled on your server while tunneling, and shut the tunnel down when you're done testing.

### Validate with MCP Inspector

Before connecting to Claude, use the [MCP Inspector](https://modelcontextprotocol.io/docs/tools/inspector) to verify protocol compliance, exercise your auth flow, and inspect tool schemas. With your server running, run the Inspector's command-line mode from a terminal against your server's URL, replacing `http://localhost:3000/mcp` with your own:

```bash theme={null}
npx @modelcontextprotocol/inspector --cli http://localhost:3000/mcp --transport http --method tools/list
```

The command lists the tools your server advertises. Change `--method` to `tools/call` with `--tool-name` and `--tool-arg` options to call one.

## Detect Claude as the client

Claude identifies itself in the MCP `initialize` handshake through `clientInfo`, but the exact value depends on the surface and the request path. You may see `"name": "claude-ai"`, `"name": "Anthropic"`, sometimes with a service suffix, or `"name": "claude-code"`. One handshake looks like this:

```json theme={null}
{ "clientInfo": { "name": "Anthropic", "version": "1.0.0" } }
```

Don't gate behavior on an exact `name` or `version` string, because both vary across surfaces, request paths, and releases. Use `clientInfo` for telemetry and coarse feature detection only. It's also unauthenticated: any client can claim any name, so it must never feed an authorization decision.

## Prepare a test account for Verified review

Community listings don't need a test account. Verified review includes a hands-on test, so if your connector needs sign-in, a reviewer emails you to ask for test access. Have a test or sandbox account ready, not a real customer account. Fill it with sample data rather than leaving it empty, so reviewers can exercise real functionality: list real records, search real data, and exercise write tools on real resources. Don't put credentials in the developer portal.

## Debug connection failures

Use server-side logging on your end and the MCP Inspector to diagnose connection failures. An `initialize` timeout commonly has one of these causes:

* **Slow OAuth endpoints**: keep discovery, registration, and token responses under ten seconds, as described in [endpoint latency](/docs/connectors/building/authentication#endpoint-latency)
* **Strict `Origin`-header validation**: an overly strict check rejects Anthropic's requests
* **Firewalls**: a firewall drops Anthropic's egress traffic

If your infrastructure logs show `403 Forbidden` responses your application didn't generate, your CDN or WAF is likely blocking Anthropic's traffic. See [firewall or WAF blocks traffic from Anthropic](/docs/connectors/building/troubleshooting#firewall-or-waf-blocks-traffic-from-anthropic) for the fix.

For a structured walkthrough of the "Couldn't reach the MCP server" and "Authorization failed" errors, see [Troubleshoot your connector](/docs/connectors/building/troubleshooting). It includes DNS resolution checks, OAuth discovery diagnostics, and how to find the `ofid_` reference ID to include in a support request.

## Next steps

* [Troubleshoot your connector](/docs/connectors/building/troubleshooting): diagnose each error message Claude shows for a failed connection or tool call
* [Plugin structure and testing](/docs/plugins/build): bundle your tested connector with skills so people install both together
* [Publish to the directory](/docs/directory/publish): submit your connector for review and listing