# Troubleshoot your connector
Source: https://claude.com/docs/connectors/building/troubleshooting

Diagnose and resolve common connection, authorization, and tool-call failures for custom and directory MCP connectors

These errors appear in Claude, on claude.ai or in the desktop app, when someone uses your MCP server as a connector: either when they connect it and sign in, or later when Claude calls one of your tools in a conversation. You usually meet them first yourself while [testing your server as a custom connector](/docs/connectors/building/testing#test-in-claude-as-a-custom-connector) before you submit it, and the same messages are what your users see after it's listed. Each message covers several causes on your side.

This page is for the developer of the MCP server. Start with the section for the message Claude showed:

* [Couldn't reach the MCP server](#couldn%E2%80%99t-reach-the-mcp-server): Claude can't complete the connection handshake with your server
* [Authorization with the MCP server failed](#authorization-with-the-mcp-server-failed): the OAuth flow starts but doesn't complete, or your server URL redirects to a different host
* [Unexpected error while invoking tool](#unexpected-error-while-invoking-tool): the connector is connected but a tool call fails

If none of the causes match, run the [diagnostic checklist](#diagnostic-checklist), then [report the problem to Anthropic](#report-the-problem-to-anthropic) with the reference ID from the error.

## Couldn't reach the MCP server

This error appears when Claude can't complete the connection handshake. Despite the wording, it isn't always a network failure. Work through these causes in the order listed.

### Hostname resolves to a private IP

claude.ai connectors run on Anthropic's infrastructure and reach your server over the public internet. Before making any request, Claude resolves your server's hostname and validates the result. If any resolved address isn't globally routable, Claude rejects the connection before any HTTP request leaves Anthropic's network. Your server's access logs see nothing, and Claude reports "Couldn't reach."

Claude rejects the connection when the hostname meets any of these conditions:

* Resolves to a private address in `10.0.0.0/8`, `172.16.0.0/12`, or `192.168.0.0/16`
* Resolves to a carrier-grade NAT address in `100.64.0.0/10`
* Resolves to a loopback or link-local address
* Resolves to a mix of public and non-public addresses, because every returned address must be globally routable
* Has no `A` record from public DNS. Connectors are IPv4-only, so a hostname that only publishes `AAAA` records can't be reached

These setups commonly produce a non-routable address:

* **Works in Claude Code or `curl` but not claude.ai**: the CLI and `curl` connect from your machine, while claude.ai connects from Anthropic's servers. If your hostname resolves differently inside and outside your network, known as split-horizon DNS, claude.ai may be getting a private IP
* **Dynamic DNS providers**: dynamic DNS hostnames often resolve to a home network behind NAT or carrier-grade NAT
* **Internal corporate DNS**: a hostname that resolves on your VPN won't resolve to a routable address from the public internet

**How to check:** Run `dig +short your-server.example.com` from a machine outside your network, or use a public DNS lookup service. Every returned address must be globally routable.

**How to fix:** Expose your server through a publicly routable endpoint, such as a cloud host with a public IP, a public reverse proxy, or a tunnel. See [test a local server](/docs/connectors/building/testing#test-a-local-server) for the recommended tunnel setup.

### Firewall or WAF blocks traffic from Anthropic

If your hostname resolves correctly but a CDN, WAF, bot-management rule, or rate limiter in front of your server blocks the request, the connection fails before your application sees it.

**How to check:** Look for `403` or `429` responses in your edge or CDN logs that your application didn't generate, especially during a Connect attempt.

**How to fix:** Allowlist Anthropic's published outbound IP range in your WAF or CDN configuration, or exempt your MCP and OAuth paths from the blocking rule. The current range is on the [IP address reference](https://platform.claude.com/docs/en/api/ip-addresses) page.

### Your server URL redirects to a different host

If your registered MCP URL returns a `301`, `302`, `307`, or `308` redirect to a different host, such as apex to `www.`, region routing, or vanity domain to CDN, Claude drops the `Authorization` header on the redirect per standard HTTP client security behavior. The redirect target receives an unauthenticated request and returns `401`, and the connection fails with "Authorization with the MCP server failed."

The dropped `Authorization` header on a redirect also explains the common report "works in MCP Inspector or Claude Code CLI but not claude.ai." Local clients fail fast on a redirect, so the misconfiguration is visible immediately. claude.ai follows the redirect, drops the credential, and the failure surfaces later as an authorization error.

**How to check:** Run `curl -sI https://your-server.example.com/your-mcp-path` and look at the response status and `Location` header. If you see a `3xx` status pointing at a different host, that target is the URL you should register.

**How to fix:** Register the URL your server actually listens on, not a URL that redirects to it. Common culprits are apex-to-`www.` canonicalization, geographic or region routing, and vanity-domain-to-CDN redirects.

### OAuth discovery fails

If your server requires authentication, Claude performs OAuth discovery before it can connect. A discovery failure can surface as "Couldn't reach" even though your MCP endpoint itself is reachable, or as a sign-in that redirects to `/authorize` on your MCP server's host and fails there. The redirect happens when Claude can't read your [RFC 9728](https://www.rfc-editor.org/rfc/rfc9728) protected resource metadata and falls back to treating your MCP server's origin as the authorization server, so the browser opens a sign-in page that doesn't exist on your server. These are the most common causes:

* **Discovery metadata returns 404**: if your `401` response doesn't include a `WWW-Authenticate` header with a `resource_metadata` pointer, Claude looks for protected resource metadata and authorization server metadata at the standard `/.well-known/` paths on your MCP server's origin. If those paths return `404` and you haven't pointed Claude elsewhere, Claude can't locate your authorization server
* **No way to register a client**: Claude needs one of [RFC 7591 dynamic client registration](https://www.rfc-editor.org/rfc/rfc7591) (a `registration_endpoint` in your authorization server metadata), [Client ID Metadata Documents](/docs/connectors/building/authentication#dcr-and-cimd-details) (`"client_id_metadata_document_supported": true`), or a pre-registered client. Without any of these, Claude can't obtain a client identity. See [supported authentication types](/docs/connectors/building/authentication#supported-authentication-types)
* **Authorization server is on a different host than the MCP server**: Claude discovers protected resource metadata from your MCP server, then makes a second round of discovery requests against the authorization server host listed in `authorization_servers`. If that host is behind a different CDN or WAF, it must also be reachable from Anthropic's egress range. See [Serve discovery metadata](/docs/connectors/building/authentication#serve-discovery-metadata)
* **A proxy or hosting platform alters the discovery response**: a layer in front of your server can rename or drop the `WWW-Authenticate` header, or answer `403` on the `/.well-known/` paths before the request reaches your application. Check the response at the deployed edge with `curl` from a public network, not with a tool that runs inside your platform

**How to check:** From a public network, request each discovery document:

```bash theme={null}
curl -i https://your-server.example.com/.well-known/oauth-protected-resource
curl -i https://your-server.example.com/.well-known/oauth-authorization-server
curl -i https://your-server.example.com/.well-known/openid-configuration
```

If your MCP endpoint includes a path component, such as `https://your-server.example.com/mcp`, append it to the well-known path: `/.well-known/oauth-protected-resource/mcp`.

The protected resource metadata should return `200` with valid JSON. For authorization server metadata, your server only needs to answer one of the two discovery endpoints. Claude tries `/.well-known/oauth-authorization-server` ([RFC 8414](https://www.rfc-editor.org/rfc/rfc8414)) first, then falls back to `/.well-known/openid-configuration` ([OpenID Connect Discovery 1.0](https://openid.net/specs/openid-connect-discovery-1_0.html)). A `404` on one is expected if the other returns `200`. Most hosted identity providers, including Auth0, Okta, Microsoft Entra, Keycloak, and Supabase Auth, only serve `/.well-known/openid-configuration`.

Whichever metadata document resolves should advertise a `registration_endpoint` (DCR), `"client_id_metadata_document_supported": true` (CIMD), or you should be using pre-registered credentials. In a cross-host setup, run the protected-resource curl against your MCP server and the two authorization-server curls against your authorization server's issuer host.

## Authorization with the MCP server failed

This error usually appears after the OAuth flow has started. These are the most common causes:

* **Issuer mismatch**: the `issuer` value in your authorization server metadata must match the issuer that signs your tokens. If your tokens come from a third-party identity provider but your metadata advertises a different issuer URL, validation can fail
* **Audience mismatch**: the [MCP authorization spec](https://modelcontextprotocol.io/specification/2025-11-25/basic/authorization#token-handling) requires your server to verify each access token was issued for it. Claude sends the [RFC 8707](https://www.rfc-editor.org/rfc/rfc8707) `resource` parameter on authorization and token requests, set to the canonical form of your MCP server URL, including any path component. The canonical form has a lowercase scheme and host, no trailing slash, no fragment, and no default port. Your authorization server should issue tokens with that audience, and your MCP server should accept the canonical value when checking `aud` rather than doing a strict byte-for-byte comparison against what the user typed. Or use whatever audience-binding mechanism your token format supports, as long as it confirms the token was minted for your server and not another service
* **PKCE not supported**: Claude includes a PKCE `code_challenge` with `code_challenge_method=S256` in every authorization request. If your authorization server doesn't implement S256 PKCE, the flow fails at the token endpoint. The [MCP authorization spec](https://modelcontextprotocol.io/specification/2025-11-25/basic/authorization#authorization-code-protection) also requires authorization servers to advertise `"code_challenge_methods_supported": ["S256"]` so spec-compliant clients can verify support before starting the flow
* **Refresh failures**: use RFC 6749-compliant error codes when a refresh token expires. See [token refresh](/docs/connectors/building/authentication#token-refresh)
* **Slow token endpoint**: Claude waits up to 10 seconds for your `/token` response. If no response bytes arrive in that window, the flow fails here even if your server eventually issues the token. Check the end-to-end latency of your token handler and any proxy or gateway in front of it. See [endpoint latency](/docs/connectors/building/authentication#endpoint-latency)
* **Your server URL redirects to a different host**: when the URL you registered redirects to another hostname, Claude drops the `Authorization` header as it follows the redirect, the redirect target returns `401`, and the connection fails with this message. See [Your server URL redirects to a different host](#your-server-url-redirects-to-a-different-host) for how to find and fix the redirect

### Microsoft Entra ID rejects the resource value

If your authorization server is Microsoft Entra ID and the token request fails with `AADSTS9010010`, sometimes surfaced as `invalid_target`, Entra is rejecting the `resource` value Claude sends because it doesn't match any Application ID URI registered on your app. Claude sets `resource` to your MCP server URL, including the path. Entra issues a token when that value is listed under **Expose an API > Application ID URI**, which is `identifierUris` in the manifest, on the app registration that represents your protected API. The default `api://{client-id}` URI alone isn't sufficient here, because Claude sends the full MCP server URL as the resource value.

> [!NOTE]
>
> If your organization runs Claude Desktop on third-party inference, an administrator can [omit the resource parameter](/docs/third-party/claude-desktop/mcp-sign-in#omit-the-resource-parameter) instead of registering the URL.

**How to fix:** Register the MCP server URL on the API app registration:

**1. Open the API app registration**

In the [Microsoft Entra admin center](https://entra.microsoft.com), open the app registration that represents your protected API. If you have separate registrations for the OAuth client and the API, this is the API registration, not the client.

**2. Set the access token version**

If your MCP server URL is on a domain that your tenant hasn't verified, such as a vendor's hostname or `*.azurewebsites.net`, do this step. Entra by default rejects such a URL while the app registration issues v1.0 access tokens, as described in [Microsoft's identifier URI restrictions](https://learn.microsoft.com/en-us/entra/identity-platform/identifier-uri-restrictions).

> [!WARNING]
>
> Setting the version to `2` changes the access tokens that every calling app gets for this API. First confirm that every service that validates them accepts v2.0 tokens, including your MCP server, whoever runs it. Among the differences in [Microsoft's access token claims reference](https://learn.microsoft.com/en-us/entra/identity-platform/access-token-claims-reference), `iss` changes and ends in `/v2.0`, `aud` is the API app's Application (client) ID, and `upn` is absent by default. If a service can't accept them, use a separate app registration, a custom domain, or `use_guid` instead. While the URL is registered, you can't return to v1.0 tokens without a tenant administrator's exemption from Microsoft's identifier URI restrictions.

Select **Manifest**, set `requestedAccessTokenVersion` in the `api` object to `2`, and select **Save** before you add the URL.

**3. Add the MCP server URL as an Application ID URI**

Under **Expose an API**, add your MCP server URL as an additional [Application ID URI](https://learn.microsoft.com/en-us/entra/identity-platform/quickstart-configure-app-expose-web-apis). The value must match exactly, including the path, without a trailing slash.

**4. Allow the API's token audiences**

If your server validates the token audience, such as through Azure App Service Authentication, add the API app's Application (client) ID and its `api://` URI to the allowed token audiences so your server accepts tokens issued for the API. If the app registration issues v1.0 tokens, also add the MCP server URL, because `aud` can then be that URL. This is the **Allowed token audiences** setting, not **Allowed client applications**, which is a different list.

**5. Confirm the client's API permission**

If the OAuth client and the API are separate app registrations, confirm the client has an admin-consented API permission for the scope your API exposes.

> [!NOTE]
>
> To keep the API app registration on v1.0 tokens, use one of these options instead:
>
> * **Separate app registration**: if your MCP server accepts v2.0 tokens, create an app registration for it alone, expose a scope on it, follow these steps there, and have clients request that scope
> * **Custom domain**: serve the MCP server from a custom domain verified in your tenant and register that URL
> * **`use_guid`**: add the `aud` optional claim with the `use_guid` property before you add the URL, as described in Microsoft's [Secure a Model Context Protocol (MCP) server with Microsoft Entra ID](https://learn.microsoft.com/en-us/entra/agent-id/secure-mcp-server-with-entra-id). `aud` then becomes the API app's Application (client) ID in every access token, so first confirm that every service that validates these tokens accepts that ID.

If the OAuth flow completes successfully on your server, meaning you see the token issued in your logs, but the connection still fails, file a [GitHub issue](https://github.com/anthropics/claude-ai-mcp/issues) with the `ofid_` reference ID and the timestamps from your server's OAuth logs.

## Unexpected error while invoking tool

This error, followed by the name of the tool, appears when your connector shows as connected and signed in but one of its tool calls fails. Claude's tool call reached your server, and your server returned an error result for it. A failed tool call isn't a connection failure, so there is no `ofid_` reference ID for it.

**How to check:** Compare the failing call inside and outside Claude:

**1. Run the call in MCP Inspector**

Run the same tool call against your server in [MCP Inspector](https://modelcontextprotocol.io/docs/tools/inspector) and compare the result with the error Claude reports.

**2. Check your server's logs**

Check your server's logs for the tool handler's error at the time of the failure, and whether the failure affects every user of your connector or one account.

If none of these is the cause, [report the problem](#report-the-problem-to-anthropic) with the tool name and the time of the failure.

## Diagnostic checklist

The checklist covers every cause on this page in the order Claude encounters them during a connection. Run through it before filing an issue.

**1. Public DNS resolution**

From a network outside your own, confirm `dig +short your-server.example.com` returns a globally routable address.

**2. Public reachability**

From a public network, confirm `curl -i https://your-server.example.com/your-mcp-path` returns a response. A `401` or `405` is fine, and a timeout or connection refused is not.

**3. No redirect**

Run `curl -sI https://your-server.example.com/your-mcp-path` and confirm the response is not a `3xx` redirect to a different host. If it is, register the redirect target instead.

**4. No WAF block**

Check your edge logs for `403` or `429` responses. Allowlist Anthropic's published egress range if needed. See the [IP address reference](https://platform.claude.com/docs/en/api/ip-addresses).

**5. Discovery metadata**

Confirm `/.well-known/oauth-protected-resource` returns `200` with valid JSON, and that one of `/.well-known/oauth-authorization-server` or `/.well-known/openid-configuration` does the same. Only one is needed. The authorization server metadata should include a `registration_endpoint` (DCR) or advertise `"client_id_metadata_document_supported": true` (CIMD), or you should be using pre-registered credentials, and it should advertise `"code_challenge_methods_supported": ["S256"]`.

**6. Cross-host hint**

If your authorization server is on a different host than your MCP server, confirm your protected resource metadata's `authorization_servers` field points at it, and that the authorization server's host is reachable from Anthropic's egress range and answers `/.well-known/openid-configuration` or `/.well-known/oauth-authorization-server`. See [Serve discovery metadata](/docs/connectors/building/authentication#serve-discovery-metadata).

**7. Collect the reference ID**

Reproduce the failure and copy the `ofid_` value from the error URL, then [report the problem](#report-the-problem-to-anthropic) with it.

## Report the problem to Anthropic

If the checklist doesn't find the cause, report the failure on the [`anthropics/claude-ai-mcp` issue tracker](https://github.com/anthropics/claude-ai-mcp/issues). When a connection or sign-in fails on claude.ai, the error message and the page URL include a reference ID that starts with `ofid_`, for example:

```text theme={null}
.../customize/connectors?step=start_error&flow_id=ofid_d32594c73257a651
```

Include that ID, your server URL, and what your server-side logs show during the attempt. The ID lets Anthropic trace the exact failure on its side, and it's time-limited, so report soon after the failure. For a tool-call failure there's no reference ID; include the tool name, the time of the failure in UTC, and the connector URL instead.

## Related resources

* [Authentication for connectors](/docs/connectors/building/authentication): OAuth requirements and supported auth types
* [Lazy authentication](/docs/connectors/building/lazy-authentication): the `401` and `WWW-Authenticate` discovery handshake
* [Test your connector](/docs/connectors/building/testing): how to test your server before publishing
* [IP address reference](https://platform.claude.com/docs/en/api/ip-addresses): Anthropic's published IP ranges for allowlisting