# Decide what to include in your plugin
Source: https://claude.com/docs/connectors/building/what-to-build

Decide which pieces your Claude plugin needs: an MCP connector backed by a server you host, skills, commands, agents, or UI, and how they're listed together.

When you build for people who use Claude, you build a plugin. A plugin can package any combination of these pieces:

* An MCP connector that gives Claude access to your product
* Skills that teach Claude your workflows
* Commands and agents
* Interactive UI on the connector

A plugin with only a connector or only skills is complete.

This page is for developers deciding which of those pieces their plugin needs. Once you've decided, [Plugin structure and testing](/docs/plugins/build), [Build an MCP server for Claude](/docs/connectors/building/index), and [Publish to the directory](/docs/directory/publish) cover the work.

> [!NOTE]
>
> * If you're choosing what to add to your own Claude rather than what to build, see [Connectors, skills, and plugins](/docs/extend/overview), which compares the three from the user's side
> * If you're building for your own organization and not listing publicly, the same decisions apply, and you distribute the result as a [custom connector](/docs/connectors/custom/add-unlisted#add-a-connector-by-url) and an [organization plugin](/docs/plugins/admin) instead of through the directory

## Reach your product with an MCP connector

Include an MCP connector when Claude needs to read from or act in your product or data. The connector points at a remote MCP server that you build and host, with [OAuth sign-in](/docs/connectors/building/authentication) if your tools act on the user's own account. [Build an MCP server for Claude](/docs/connectors/building/index) covers the server, and [Build your first MCP server for Claude](/docs/connectors/building/quickstart) is the place to start if you haven't written one.

Once the server is live, people can use your product in chat on web, desktop, and mobile, in Cowork, and in Claude Code. Tools you add to the server later reach every plugin that references it without a new plugin release.

A plugin can reference remote and local MCP servers, and more than one of each. A remote server reaches users on every surface. A local one runs in Claude Code and in a Cowork session that runs on the user's computer in the desktop app, not in chat, so most plugins reference remote servers.

If you already have a public API or CLI that Claude can use directly, the plugin can leave the connector out: its skills teach Claude to use that API or CLI instead.

## Teach Claude your workflows with skills

Include skills when you want Claude to use your product the way it's meant to be used, instead of however each user happens to prompt. A connector on its own leaves Claude to work out your workflow from tool names. The skills are where you put the sequence of steps, the defaults, and what good output looks like.

A connector with a few well-named tools that Claude can use without guidance may not need skills. You can't submit a skill to the directory on its own, so a plugin is also how skills reach the directory.

## Add commands, agents, and UI

Commands, agents, and UI are optional pieces, and each fits a particular need:

* **Commands**: named actions people run themselves, such as `/your-plugin:weekly-report`, for tasks they start deliberately rather than describe
* **Agents**: specialists Claude can delegate part of a task to. Cowork and Claude Code run them. Chat skips them except in a conversation with the [unified Claude experience](https://support.claude.com/en/articles/16761823-claude-cowork-and-chat-are-one-claude), as [Plugin feature support across platforms](/docs/plugins/platform-support) lists
* **An MCP App**: interactive UI that your connector shows in the conversation, such as a form or a chart. [Add interactive UI with MCP Apps](/docs/connectors/building/mcp-apps/getting-started) covers building one

## Package and list the plugin

Most plugins for a product include both an MCP connector and skills: the connector so Claude can reach the product, and the skills so Claude uses it the way you intend. Everything in the plugin is packaged together, so one listing gives people all of it.

When you list the plugin, submit the server too: the plugin as a plugin bundle and the server as an MCP connector. Submitting the server as a connector gives your organization the connector's listing and its dashboard, and lets you pair the two listings. [Submit your plugin, and your MCP server as a connector](/docs/directory/publish#submit-your-plugin-and-your-mcp-server-as-a-connector) explains the pairing.

The diagram shows what the server and the plugin each give people. The server gives them your connector. The plugin adds your skills and points to that same server.

![Diagram in two columns. Left, what you ship: 1, a remote MCP server you host, with your tools; 2, a plugin holding a connector entry with your server's URL and skills that teach Claude how to use your product. Right, what people get: your connector, so Claude can reach your product, and your skills, so Claude uses it the way you intend, in Chat, Cowork, and Claude Code. Three straight arrows: from the server across to your connector, labeled people connect to it; from the plugin's connector entry up to the server, labeled points to the same server; and from the plugin's skills across to your skills, labeled people add the plugin.](https://mintcdn.com/claude-ai/-njlLvrWxFCRdJVz/images/extend/what-you-ship.svg?fit=max\&auto=format\&n=-njlLvrWxFCRdJVz\&q=85\&s=532adf863a7d27314b67c68b561ee94d)

In a plugin, you reference a remote MCP server by URL. If a user has both your directory connector and your plugin installed, Claude sees one set of tools, because the plugin and the connector point at the same server.

If your plugin references an MCP URL that isn't in the directory, the user first adds it as a custom connector from the plugin's page, and it's then labeled as custom. On Team and Enterprise plans, an Owner adds the connector for the organization, and members then connect with their own account.

## Next steps

* [Plugin structure and testing](/docs/plugins/build): write the folder that packages your connector, skills, and the rest, and installs on every surface
* [Build an MCP server for Claude](/docs/connectors/building/index): implement the server and its authentication, and test it against Claude
* [Publish to the directory](/docs/directory/publish): submit the plugin, and its MCP server as a connector, from the [developer portal](https://claude.ai/directory/manage). Anyone on a paid Claude plan can submit, and on Team and Enterprise an Owner submits